---
# generated by https://github.com/hashicorp/terraform-plugin-docs
page_title: "anthropic_beta_agent Data Source - Anthropic"
subcategory: ""
description: |-
  A Managed Agents agent.
---

# anthropic_beta_agent (Data Source)

A Managed Agents `agent`.



<!-- schema generated by tfplugindocs -->
## Schema

### Required

- `agent_id` (String) Unique identifier of the agent to retrieve.

### Optional

- `betas` (List of String) Values to send in the `anthropic-beta` header, in addition to `managed-agents-2026-04-01` (always sent) and the provider's `betas`.
- `version` (Number) Agent version. Omit for the most recent version. Must be at least 1 if specified.

### Read-Only

- `archived_at` (String) When the agent was archived. Null if not archived.
- `created_at` (String) A timestamp in RFC 3339 format
- `description` (String)
- `execution_identity` (Attributes) Execution principal for runs of this agent. Always present; `{"type": "service_account"}` when runs carry no customer-named principal. (see [below for nested schema](#nestedatt--execution_identity))
- `id` (String) Unique identifier of the agent to retrieve.
- `mcp_servers` (Attributes List) (see [below for nested schema](#nestedatt--mcp_servers))
- `metadata` (Map of String)
- `model` (Attributes) Model identifier and configuration. (see [below for nested schema](#nestedatt--model))
- `multiagent` (Attributes) Multiagent orchestration configuration. Null when the agent is single-threaded. (see [below for nested schema](#nestedatt--multiagent))
- `name` (String)
- `skills` (Attributes List) (see [below for nested schema](#nestedatt--skills))
- `system` (String)
- `tools` (Attributes List) (see [below for nested schema](#nestedatt--tools))
- `updated_at` (String) A timestamp in RFC 3339 format

<a id="nestedatt--execution_identity"></a>
### Nested Schema for `execution_identity`

Read-Only:

- `aws_role` (Attributes) (see [below for nested schema](#nestedatt--execution_identity--aws_role))
- `service_account` (Attributes) (see [below for nested schema](#nestedatt--execution_identity--service_account))

<a id="nestedatt--execution_identity--aws_role"></a>
### Nested Schema for `execution_identity.aws_role`

Read-Only:

- `role_arn` (String) The IAM role's ARN.


<a id="nestedatt--execution_identity--service_account"></a>
### Nested Schema for `execution_identity.service_account`



<a id="nestedatt--mcp_servers"></a>
### Nested Schema for `mcp_servers`

Read-Only:

- `url` (Attributes) (see [below for nested schema](#nestedatt--mcp_servers--url))

<a id="nestedatt--mcp_servers--url"></a>
### Nested Schema for `mcp_servers.url`

Read-Only:

- `name` (String)
- `url` (String, Sensitive)



<a id="nestedatt--model"></a>
### Nested Schema for `model`

Read-Only:

- `effort` (Attributes) How hard Claude works on each inference call. One of `low`, `medium`, `high`, `xhigh`, `max`. Always present; resolved to the per-model default at save time when not supplied. (see [below for nested schema](#nestedatt--model--effort))
- `id` (String) The model that will power your agent.

See [models](https://docs.anthropic.com/en/docs/models-overview) for additional details and options.
- `inference_geo` (String) Geographic region for model inference. When unset, requests fall through to the workspace's default_inference_geo.
- `speed` (String) Inference speed mode. `fast` provides significantly faster output token generation at premium pricing. Defaults to `standard`. Not all models support `fast`; invalid combinations are rejected at create time.
Available values: "standard", "fast".

<a id="nestedatt--model--effort"></a>
### Nested Schema for `model.effort`

Read-Only:

- `high` (Attributes) (see [below for nested schema](#nestedatt--model--effort--high))
- `low` (Attributes) (see [below for nested schema](#nestedatt--model--effort--low))
- `max` (Attributes) (see [below for nested schema](#nestedatt--model--effort--max))
- `medium` (Attributes) (see [below for nested schema](#nestedatt--model--effort--medium))
- `xhigh` (Attributes) (see [below for nested schema](#nestedatt--model--effort--xhigh))

<a id="nestedatt--model--effort--high"></a>
### Nested Schema for `model.effort.high`


<a id="nestedatt--model--effort--low"></a>
### Nested Schema for `model.effort.low`


<a id="nestedatt--model--effort--max"></a>
### Nested Schema for `model.effort.max`


<a id="nestedatt--model--effort--medium"></a>
### Nested Schema for `model.effort.medium`


<a id="nestedatt--model--effort--xhigh"></a>
### Nested Schema for `model.effort.xhigh`




<a id="nestedatt--multiagent"></a>
### Nested Schema for `multiagent`

Read-Only:

- `coordinator` (Attributes) (see [below for nested schema](#nestedatt--multiagent--coordinator))
- `multiagent_20261001` (Attributes) (see [below for nested schema](#nestedatt--multiagent--multiagent_20261001))

<a id="nestedatt--multiagent--coordinator"></a>
### Nested Schema for `multiagent.coordinator`

Read-Only:

- `agents` (Attributes List) Agents the coordinator may spawn as session threads, each resolved to a specific version. (see [below for nested schema](#nestedatt--multiagent--coordinator--agents))

<a id="nestedatt--multiagent--coordinator--agents"></a>
### Nested Schema for `multiagent.coordinator.agents`

Read-Only:

- `advisor` (Attributes) (see [below for nested schema](#nestedatt--multiagent--coordinator--agents--advisor))
- `agent` (Attributes) (see [below for nested schema](#nestedatt--multiagent--coordinator--agents--agent))

<a id="nestedatt--multiagent--coordinator--agents--advisor"></a>
### Nested Schema for `multiagent.coordinator.agents.advisor`

Read-Only:

- `model` (String) The advisor model id.


<a id="nestedatt--multiagent--coordinator--agents--agent"></a>
### Nested Schema for `multiagent.coordinator.agents.agent`

Read-Only:

- `id` (String)
- `version` (Number)




<a id="nestedatt--multiagent--multiagent_20261001"></a>
### Nested Schema for `multiagent.multiagent_20261001`

Read-Only:

- `advisor` (Attributes) Whether the session's primary thread can consult an advisor model. (see [below for nested schema](#nestedatt--multiagent--multiagent_20261001--advisor))
- `subagents` (Attributes) Whether the agent can spawn session threads. (see [below for nested schema](#nestedatt--multiagent--multiagent_20261001--subagents))
- `workflows` (Attributes) Whether the agent can start workflow runs. (see [below for nested schema](#nestedatt--multiagent--multiagent_20261001--workflows))

<a id="nestedatt--multiagent--multiagent_20261001--advisor"></a>
### Nested Schema for `multiagent.multiagent_20261001.advisor`

Read-Only:

- `disabled` (Attributes) (see [below for nested schema](#nestedatt--multiagent--multiagent_20261001--advisor--disabled))
- `enabled` (Attributes) (see [below for nested schema](#nestedatt--multiagent--multiagent_20261001--advisor--enabled))

<a id="nestedatt--multiagent--multiagent_20261001--advisor--disabled"></a>
### Nested Schema for `multiagent.multiagent_20261001.advisor.disabled`


<a id="nestedatt--multiagent--multiagent_20261001--advisor--enabled"></a>
### Nested Schema for `multiagent.multiagent_20261001.advisor.enabled`

Read-Only:

- `model` (String) The advisor model id.



<a id="nestedatt--multiagent--multiagent_20261001--subagents"></a>
### Nested Schema for `multiagent.multiagent_20261001.subagents`

Read-Only:

- `disabled` (Attributes) (see [below for nested schema](#nestedatt--multiagent--multiagent_20261001--subagents--disabled))
- `enabled` (Attributes) (see [below for nested schema](#nestedatt--multiagent--multiagent_20261001--subagents--enabled))

<a id="nestedatt--multiagent--multiagent_20261001--subagents--disabled"></a>
### Nested Schema for `multiagent.multiagent_20261001.subagents.disabled`


<a id="nestedatt--multiagent--multiagent_20261001--subagents--enabled"></a>
### Nested Schema for `multiagent.multiagent_20261001.subagents.enabled`

Read-Only:

- `inline_agents` (Attributes) Whether the agent can define inline agents, which are not saved, when it spawns session threads. (see [below for nested schema](#nestedatt--multiagent--multiagent_20261001--subagents--enabled--inline_agents))
- `predefined_agents` (Attributes List) Predefined agents, which are saved agents that this agent can spawn as session threads, each resolved to a specific version. (see [below for nested schema](#nestedatt--multiagent--multiagent_20261001--subagents--enabled--predefined_agents))

<a id="nestedatt--multiagent--multiagent_20261001--subagents--enabled--inline_agents"></a>
### Nested Schema for `multiagent.multiagent_20261001.subagents.enabled.inline_agents`

Read-Only:

- `disabled` (Attributes) (see [below for nested schema](#nestedatt--multiagent--multiagent_20261001--subagents--enabled--inline_agents--disabled))
- `enabled` (Attributes) (see [below for nested schema](#nestedatt--multiagent--multiagent_20261001--subagents--enabled--inline_agents--enabled))

<a id="nestedatt--multiagent--multiagent_20261001--subagents--enabled--inline_agents--disabled"></a>
### Nested Schema for `multiagent.multiagent_20261001.subagents.enabled.inline_agents.disabled`


<a id="nestedatt--multiagent--multiagent_20261001--subagents--enabled--inline_agents--enabled"></a>
### Nested Schema for `multiagent.multiagent_20261001.subagents.enabled.inline_agents.enabled`



<a id="nestedatt--multiagent--multiagent_20261001--subagents--enabled--predefined_agents"></a>
### Nested Schema for `multiagent.multiagent_20261001.subagents.enabled.predefined_agents`

Read-Only:

- `id` (String)
- `version` (Number)




<a id="nestedatt--multiagent--multiagent_20261001--workflows"></a>
### Nested Schema for `multiagent.multiagent_20261001.workflows`

Read-Only:

- `disabled` (Attributes) (see [below for nested schema](#nestedatt--multiagent--multiagent_20261001--workflows--disabled))
- `enabled` (Attributes) (see [below for nested schema](#nestedatt--multiagent--multiagent_20261001--workflows--enabled))

<a id="nestedatt--multiagent--multiagent_20261001--workflows--disabled"></a>
### Nested Schema for `multiagent.multiagent_20261001.workflows.disabled`


<a id="nestedatt--multiagent--multiagent_20261001--workflows--enabled"></a>
### Nested Schema for `multiagent.multiagent_20261001.workflows.enabled`

Read-Only:

- `inline_agents` (Attributes) Whether a run's plan can define inline agents, which are not saved. (see [below for nested schema](#nestedatt--multiagent--multiagent_20261001--workflows--enabled--inline_agents))
- `predefined_agents` (Attributes List) Predefined agents, which are saved agents that a run's plan can use, each resolved to a specific version. (see [below for nested schema](#nestedatt--multiagent--multiagent_20261001--workflows--enabled--predefined_agents))

<a id="nestedatt--multiagent--multiagent_20261001--workflows--enabled--inline_agents"></a>
### Nested Schema for `multiagent.multiagent_20261001.workflows.enabled.inline_agents`

Read-Only:

- `disabled` (Attributes) (see [below for nested schema](#nestedatt--multiagent--multiagent_20261001--workflows--enabled--inline_agents--disabled))
- `enabled` (Attributes) (see [below for nested schema](#nestedatt--multiagent--multiagent_20261001--workflows--enabled--inline_agents--enabled))

<a id="nestedatt--multiagent--multiagent_20261001--workflows--enabled--inline_agents--disabled"></a>
### Nested Schema for `multiagent.multiagent_20261001.workflows.enabled.inline_agents.disabled`


<a id="nestedatt--multiagent--multiagent_20261001--workflows--enabled--inline_agents--enabled"></a>
### Nested Schema for `multiagent.multiagent_20261001.workflows.enabled.inline_agents.enabled`



<a id="nestedatt--multiagent--multiagent_20261001--workflows--enabled--predefined_agents"></a>
### Nested Schema for `multiagent.multiagent_20261001.workflows.enabled.predefined_agents`

Read-Only:

- `id` (String)
- `version` (Number)






<a id="nestedatt--skills"></a>
### Nested Schema for `skills`

Read-Only:

- `anthropic` (Attributes) (see [below for nested schema](#nestedatt--skills--anthropic))
- `custom` (Attributes) (see [below for nested schema](#nestedatt--skills--custom))

<a id="nestedatt--skills--anthropic"></a>
### Nested Schema for `skills.anthropic`

Read-Only:

- `skill_id` (String)
- `version` (String)


<a id="nestedatt--skills--custom"></a>
### Nested Schema for `skills.custom`

Read-Only:

- `skill_id` (String)
- `version` (String)



<a id="nestedatt--tools"></a>
### Nested Schema for `tools`

Read-Only:

- `agent_toolset_20260401` (Attributes) (see [below for nested schema](#nestedatt--tools--agent_toolset_20260401))
- `custom` (Attributes) (see [below for nested schema](#nestedatt--tools--custom))
- `mcp_toolset` (Attributes) (see [below for nested schema](#nestedatt--tools--mcp_toolset))

<a id="nestedatt--tools--agent_toolset_20260401"></a>
### Nested Schema for `tools.agent_toolset_20260401`

Read-Only:

- `configs` (Attributes List) (see [below for nested schema](#nestedatt--tools--agent_toolset_20260401--configs))
- `default_config` (Attributes) Resolved default configuration for agent tools. (see [below for nested schema](#nestedatt--tools--agent_toolset_20260401--default_config))

<a id="nestedatt--tools--agent_toolset_20260401--configs"></a>
### Nested Schema for `tools.agent_toolset_20260401.configs`

Read-Only:

- `bash` (Attributes) (see [below for nested schema](#nestedatt--tools--agent_toolset_20260401--configs--bash))
- `edit` (Attributes) (see [below for nested schema](#nestedatt--tools--agent_toolset_20260401--configs--edit))
- `glob` (Attributes) (see [below for nested schema](#nestedatt--tools--agent_toolset_20260401--configs--glob))
- `grep` (Attributes) (see [below for nested schema](#nestedatt--tools--agent_toolset_20260401--configs--grep))
- `read` (Attributes) (see [below for nested schema](#nestedatt--tools--agent_toolset_20260401--configs--read))
- `web_fetch` (Attributes) (see [below for nested schema](#nestedatt--tools--agent_toolset_20260401--configs--web_fetch))
- `web_search` (Attributes) (see [below for nested schema](#nestedatt--tools--agent_toolset_20260401--configs--web_search))
- `write` (Attributes) (see [below for nested schema](#nestedatt--tools--agent_toolset_20260401--configs--write))

<a id="nestedatt--tools--agent_toolset_20260401--configs--bash"></a>
### Nested Schema for `tools.agent_toolset_20260401.configs.bash`

Read-Only:

- `enabled` (Boolean)
- `permission_policy` (Attributes) Permission policy for tool execution. (see [below for nested schema](#nestedatt--tools--agent_toolset_20260401--configs--bash--permission_policy))

<a id="nestedatt--tools--agent_toolset_20260401--configs--bash--permission_policy"></a>
### Nested Schema for `tools.agent_toolset_20260401.configs.bash.permission_policy`

Read-Only:

- `always_allow` (Attributes) (see [below for nested schema](#nestedatt--tools--agent_toolset_20260401--configs--bash--permission_policy--always_allow))
- `always_ask` (Attributes) (see [below for nested schema](#nestedatt--tools--agent_toolset_20260401--configs--bash--permission_policy--always_ask))
- `auto` (Attributes) (see [below for nested schema](#nestedatt--tools--agent_toolset_20260401--configs--bash--permission_policy--auto))

<a id="nestedatt--tools--agent_toolset_20260401--configs--bash--permission_policy--always_allow"></a>
### Nested Schema for `tools.agent_toolset_20260401.configs.bash.permission_policy.always_allow`


<a id="nestedatt--tools--agent_toolset_20260401--configs--bash--permission_policy--always_ask"></a>
### Nested Schema for `tools.agent_toolset_20260401.configs.bash.permission_policy.always_ask`


<a id="nestedatt--tools--agent_toolset_20260401--configs--bash--permission_policy--auto"></a>
### Nested Schema for `tools.agent_toolset_20260401.configs.bash.permission_policy.auto`




<a id="nestedatt--tools--agent_toolset_20260401--configs--edit"></a>
### Nested Schema for `tools.agent_toolset_20260401.configs.edit`

Read-Only:

- `enabled` (Boolean)
- `permission_policy` (Attributes) Permission policy for tool execution. (see [below for nested schema](#nestedatt--tools--agent_toolset_20260401--configs--edit--permission_policy))

<a id="nestedatt--tools--agent_toolset_20260401--configs--edit--permission_policy"></a>
### Nested Schema for `tools.agent_toolset_20260401.configs.edit.permission_policy`

Read-Only:

- `always_allow` (Attributes) (see [below for nested schema](#nestedatt--tools--agent_toolset_20260401--configs--edit--permission_policy--always_allow))
- `always_ask` (Attributes) (see [below for nested schema](#nestedatt--tools--agent_toolset_20260401--configs--edit--permission_policy--always_ask))
- `auto` (Attributes) (see [below for nested schema](#nestedatt--tools--agent_toolset_20260401--configs--edit--permission_policy--auto))

<a id="nestedatt--tools--agent_toolset_20260401--configs--edit--permission_policy--always_allow"></a>
### Nested Schema for `tools.agent_toolset_20260401.configs.edit.permission_policy.always_allow`


<a id="nestedatt--tools--agent_toolset_20260401--configs--edit--permission_policy--always_ask"></a>
### Nested Schema for `tools.agent_toolset_20260401.configs.edit.permission_policy.always_ask`


<a id="nestedatt--tools--agent_toolset_20260401--configs--edit--permission_policy--auto"></a>
### Nested Schema for `tools.agent_toolset_20260401.configs.edit.permission_policy.auto`




<a id="nestedatt--tools--agent_toolset_20260401--configs--glob"></a>
### Nested Schema for `tools.agent_toolset_20260401.configs.glob`

Read-Only:

- `enabled` (Boolean)
- `permission_policy` (Attributes) Permission policy for tool execution. (see [below for nested schema](#nestedatt--tools--agent_toolset_20260401--configs--glob--permission_policy))

<a id="nestedatt--tools--agent_toolset_20260401--configs--glob--permission_policy"></a>
### Nested Schema for `tools.agent_toolset_20260401.configs.glob.permission_policy`

Read-Only:

- `always_allow` (Attributes) (see [below for nested schema](#nestedatt--tools--agent_toolset_20260401--configs--glob--permission_policy--always_allow))
- `always_ask` (Attributes) (see [below for nested schema](#nestedatt--tools--agent_toolset_20260401--configs--glob--permission_policy--always_ask))
- `auto` (Attributes) (see [below for nested schema](#nestedatt--tools--agent_toolset_20260401--configs--glob--permission_policy--auto))

<a id="nestedatt--tools--agent_toolset_20260401--configs--glob--permission_policy--always_allow"></a>
### Nested Schema for `tools.agent_toolset_20260401.configs.glob.permission_policy.always_allow`


<a id="nestedatt--tools--agent_toolset_20260401--configs--glob--permission_policy--always_ask"></a>
### Nested Schema for `tools.agent_toolset_20260401.configs.glob.permission_policy.always_ask`


<a id="nestedatt--tools--agent_toolset_20260401--configs--glob--permission_policy--auto"></a>
### Nested Schema for `tools.agent_toolset_20260401.configs.glob.permission_policy.auto`




<a id="nestedatt--tools--agent_toolset_20260401--configs--grep"></a>
### Nested Schema for `tools.agent_toolset_20260401.configs.grep`

Read-Only:

- `enabled` (Boolean)
- `permission_policy` (Attributes) Permission policy for tool execution. (see [below for nested schema](#nestedatt--tools--agent_toolset_20260401--configs--grep--permission_policy))

<a id="nestedatt--tools--agent_toolset_20260401--configs--grep--permission_policy"></a>
### Nested Schema for `tools.agent_toolset_20260401.configs.grep.permission_policy`

Read-Only:

- `always_allow` (Attributes) (see [below for nested schema](#nestedatt--tools--agent_toolset_20260401--configs--grep--permission_policy--always_allow))
- `always_ask` (Attributes) (see [below for nested schema](#nestedatt--tools--agent_toolset_20260401--configs--grep--permission_policy--always_ask))
- `auto` (Attributes) (see [below for nested schema](#nestedatt--tools--agent_toolset_20260401--configs--grep--permission_policy--auto))

<a id="nestedatt--tools--agent_toolset_20260401--configs--grep--permission_policy--always_allow"></a>
### Nested Schema for `tools.agent_toolset_20260401.configs.grep.permission_policy.always_allow`


<a id="nestedatt--tools--agent_toolset_20260401--configs--grep--permission_policy--always_ask"></a>
### Nested Schema for `tools.agent_toolset_20260401.configs.grep.permission_policy.always_ask`


<a id="nestedatt--tools--agent_toolset_20260401--configs--grep--permission_policy--auto"></a>
### Nested Schema for `tools.agent_toolset_20260401.configs.grep.permission_policy.auto`




<a id="nestedatt--tools--agent_toolset_20260401--configs--read"></a>
### Nested Schema for `tools.agent_toolset_20260401.configs.read`

Read-Only:

- `enabled` (Boolean)
- `permission_policy` (Attributes) Permission policy for tool execution. (see [below for nested schema](#nestedatt--tools--agent_toolset_20260401--configs--read--permission_policy))

<a id="nestedatt--tools--agent_toolset_20260401--configs--read--permission_policy"></a>
### Nested Schema for `tools.agent_toolset_20260401.configs.read.permission_policy`

Read-Only:

- `always_allow` (Attributes) (see [below for nested schema](#nestedatt--tools--agent_toolset_20260401--configs--read--permission_policy--always_allow))
- `always_ask` (Attributes) (see [below for nested schema](#nestedatt--tools--agent_toolset_20260401--configs--read--permission_policy--always_ask))
- `auto` (Attributes) (see [below for nested schema](#nestedatt--tools--agent_toolset_20260401--configs--read--permission_policy--auto))

<a id="nestedatt--tools--agent_toolset_20260401--configs--read--permission_policy--always_allow"></a>
### Nested Schema for `tools.agent_toolset_20260401.configs.read.permission_policy.always_allow`


<a id="nestedatt--tools--agent_toolset_20260401--configs--read--permission_policy--always_ask"></a>
### Nested Schema for `tools.agent_toolset_20260401.configs.read.permission_policy.always_ask`


<a id="nestedatt--tools--agent_toolset_20260401--configs--read--permission_policy--auto"></a>
### Nested Schema for `tools.agent_toolset_20260401.configs.read.permission_policy.auto`




<a id="nestedatt--tools--agent_toolset_20260401--configs--web_fetch"></a>
### Nested Schema for `tools.agent_toolset_20260401.configs.web_fetch`

Read-Only:

- `allowed_domains` (List of String)
- `blocked_domains` (List of String)
- `enabled` (Boolean)
- `max_content_tokens` (Number)
- `permission_policy` (Attributes) Permission policy for tool execution. (see [below for nested schema](#nestedatt--tools--agent_toolset_20260401--configs--web_fetch--permission_policy))
- `url_sources` (Attributes) Which sources contribute URLs the tool may fetch, always in the object form. Null when not set, which allows every source. (see [below for nested schema](#nestedatt--tools--agent_toolset_20260401--configs--web_fetch--url_sources))

<a id="nestedatt--tools--agent_toolset_20260401--configs--web_fetch--permission_policy"></a>
### Nested Schema for `tools.agent_toolset_20260401.configs.web_fetch.permission_policy`

Read-Only:

- `always_allow` (Attributes) (see [below for nested schema](#nestedatt--tools--agent_toolset_20260401--configs--web_fetch--permission_policy--always_allow))
- `always_ask` (Attributes) (see [below for nested schema](#nestedatt--tools--agent_toolset_20260401--configs--web_fetch--permission_policy--always_ask))
- `auto` (Attributes) (see [below for nested schema](#nestedatt--tools--agent_toolset_20260401--configs--web_fetch--permission_policy--auto))

<a id="nestedatt--tools--agent_toolset_20260401--configs--web_fetch--permission_policy--always_allow"></a>
### Nested Schema for `tools.agent_toolset_20260401.configs.web_fetch.permission_policy.always_allow`


<a id="nestedatt--tools--agent_toolset_20260401--configs--web_fetch--permission_policy--always_ask"></a>
### Nested Schema for `tools.agent_toolset_20260401.configs.web_fetch.permission_policy.always_ask`


<a id="nestedatt--tools--agent_toolset_20260401--configs--web_fetch--permission_policy--auto"></a>
### Nested Schema for `tools.agent_toolset_20260401.configs.web_fetch.permission_policy.auto`



<a id="nestedatt--tools--agent_toolset_20260401--configs--web_fetch--url_sources"></a>
### Nested Schema for `tools.agent_toolset_20260401.configs.web_fetch.url_sources`

Read-Only:

- `client_tool_results` (Attributes) Which custom tools' results contribute URLs that may be fetched. Null when not set, which allows every custom tool's results. (see [below for nested schema](#nestedatt--tools--agent_toolset_20260401--configs--web_fetch--url_sources--client_tool_results))
- `server_tool_results` (Attributes) Which of the web_search and web_fetch tools' results contribute URLs that may be fetched. Null when not set, which allows both. (see [below for nested schema](#nestedatt--tools--agent_toolset_20260401--configs--web_fetch--url_sources--server_tool_results))
- `user_input` (Attributes) Whether URLs in the text of user messages may be fetched. Null when not set, which allows them. (see [below for nested schema](#nestedatt--tools--agent_toolset_20260401--configs--web_fetch--url_sources--user_input))

<a id="nestedatt--tools--agent_toolset_20260401--configs--web_fetch--url_sources--client_tool_results"></a>
### Nested Schema for `tools.agent_toolset_20260401.configs.web_fetch.url_sources.client_tool_results`

Read-Only:

- `all` (Attributes) (see [below for nested schema](#nestedatt--tools--agent_toolset_20260401--configs--web_fetch--url_sources--client_tool_results--all))
- `except` (Attributes) (see [below for nested schema](#nestedatt--tools--agent_toolset_20260401--configs--web_fetch--url_sources--client_tool_results--except))
- `none` (Attributes) (see [below for nested schema](#nestedatt--tools--agent_toolset_20260401--configs--web_fetch--url_sources--client_tool_results--none))
- `only` (Attributes) (see [below for nested schema](#nestedatt--tools--agent_toolset_20260401--configs--web_fetch--url_sources--client_tool_results--only))

<a id="nestedatt--tools--agent_toolset_20260401--configs--web_fetch--url_sources--client_tool_results--all"></a>
### Nested Schema for `tools.agent_toolset_20260401.configs.web_fetch.url_sources.client_tool_results.all`


<a id="nestedatt--tools--agent_toolset_20260401--configs--web_fetch--url_sources--client_tool_results--except"></a>
### Nested Schema for `tools.agent_toolset_20260401.configs.web_fetch.url_sources.client_tool_results.except`

Read-Only:

- `tools` (Attributes List) The tools whose results do not contribute. Between 1 and 128 entries, each with a different name. An empty list is rejected; use "all" to leave out no tool's results. (see [below for nested schema](#nestedatt--tools--agent_toolset_20260401--configs--web_fetch--url_sources--client_tool_results--except--tools))

<a id="nestedatt--tools--agent_toolset_20260401--configs--web_fetch--url_sources--client_tool_results--except--tools"></a>
### Nested Schema for `tools.agent_toolset_20260401.configs.web_fetch.url_sources.client_tool_results.except.tools`

Read-Only:

- `name` (String) Name of the tool. Compared exactly, so upper and lower case letters are different.



<a id="nestedatt--tools--agent_toolset_20260401--configs--web_fetch--url_sources--client_tool_results--none"></a>
### Nested Schema for `tools.agent_toolset_20260401.configs.web_fetch.url_sources.client_tool_results.none`


<a id="nestedatt--tools--agent_toolset_20260401--configs--web_fetch--url_sources--client_tool_results--only"></a>
### Nested Schema for `tools.agent_toolset_20260401.configs.web_fetch.url_sources.client_tool_results.only`

Read-Only:

- `tools` (Attributes List) The tools whose results contribute. Between 1 and 128 entries, each with a different name. An empty list is rejected; use "none" to allow no tool's results. (see [below for nested schema](#nestedatt--tools--agent_toolset_20260401--configs--web_fetch--url_sources--client_tool_results--only--tools))

<a id="nestedatt--tools--agent_toolset_20260401--configs--web_fetch--url_sources--client_tool_results--only--tools"></a>
### Nested Schema for `tools.agent_toolset_20260401.configs.web_fetch.url_sources.client_tool_results.only.tools`

Read-Only:

- `name` (String) Name of the tool. Compared exactly, so upper and lower case letters are different.




<a id="nestedatt--tools--agent_toolset_20260401--configs--web_fetch--url_sources--server_tool_results"></a>
### Nested Schema for `tools.agent_toolset_20260401.configs.web_fetch.url_sources.server_tool_results`

Read-Only:

- `all` (Attributes) (see [below for nested schema](#nestedatt--tools--agent_toolset_20260401--configs--web_fetch--url_sources--server_tool_results--all))
- `except` (Attributes) (see [below for nested schema](#nestedatt--tools--agent_toolset_20260401--configs--web_fetch--url_sources--server_tool_results--except))
- `none` (Attributes) (see [below for nested schema](#nestedatt--tools--agent_toolset_20260401--configs--web_fetch--url_sources--server_tool_results--none))
- `only` (Attributes) (see [below for nested schema](#nestedatt--tools--agent_toolset_20260401--configs--web_fetch--url_sources--server_tool_results--only))

<a id="nestedatt--tools--agent_toolset_20260401--configs--web_fetch--url_sources--server_tool_results--all"></a>
### Nested Schema for `tools.agent_toolset_20260401.configs.web_fetch.url_sources.server_tool_results.all`


<a id="nestedatt--tools--agent_toolset_20260401--configs--web_fetch--url_sources--server_tool_results--except"></a>
### Nested Schema for `tools.agent_toolset_20260401.configs.web_fetch.url_sources.server_tool_results.except`

Read-Only:

- `tools` (Attributes List) The tools whose results do not contribute. Between 1 and 128 entries, each with a different name. An empty list is rejected; use "all" to leave out no tool's results. (see [below for nested schema](#nestedatt--tools--agent_toolset_20260401--configs--web_fetch--url_sources--server_tool_results--except--tools))

<a id="nestedatt--tools--agent_toolset_20260401--configs--web_fetch--url_sources--server_tool_results--except--tools"></a>
### Nested Schema for `tools.agent_toolset_20260401.configs.web_fetch.url_sources.server_tool_results.except.tools`

Read-Only:

- `name` (String) Name of the tool. Compared exactly, so upper and lower case letters are different.



<a id="nestedatt--tools--agent_toolset_20260401--configs--web_fetch--url_sources--server_tool_results--none"></a>
### Nested Schema for `tools.agent_toolset_20260401.configs.web_fetch.url_sources.server_tool_results.none`


<a id="nestedatt--tools--agent_toolset_20260401--configs--web_fetch--url_sources--server_tool_results--only"></a>
### Nested Schema for `tools.agent_toolset_20260401.configs.web_fetch.url_sources.server_tool_results.only`

Read-Only:

- `tools` (Attributes List) The tools whose results contribute. Between 1 and 128 entries, each with a different name. An empty list is rejected; use "none" to allow no tool's results. (see [below for nested schema](#nestedatt--tools--agent_toolset_20260401--configs--web_fetch--url_sources--server_tool_results--only--tools))

<a id="nestedatt--tools--agent_toolset_20260401--configs--web_fetch--url_sources--server_tool_results--only--tools"></a>
### Nested Schema for `tools.agent_toolset_20260401.configs.web_fetch.url_sources.server_tool_results.only.tools`

Read-Only:

- `name` (String) Name of the tool. Compared exactly, so upper and lower case letters are different.




<a id="nestedatt--tools--agent_toolset_20260401--configs--web_fetch--url_sources--user_input"></a>
### Nested Schema for `tools.agent_toolset_20260401.configs.web_fetch.url_sources.user_input`

Read-Only:

- `all` (Attributes) (see [below for nested schema](#nestedatt--tools--agent_toolset_20260401--configs--web_fetch--url_sources--user_input--all))
- `none` (Attributes) (see [below for nested schema](#nestedatt--tools--agent_toolset_20260401--configs--web_fetch--url_sources--user_input--none))

<a id="nestedatt--tools--agent_toolset_20260401--configs--web_fetch--url_sources--user_input--all"></a>
### Nested Schema for `tools.agent_toolset_20260401.configs.web_fetch.url_sources.user_input.all`


<a id="nestedatt--tools--agent_toolset_20260401--configs--web_fetch--url_sources--user_input--none"></a>
### Nested Schema for `tools.agent_toolset_20260401.configs.web_fetch.url_sources.user_input.none`





<a id="nestedatt--tools--agent_toolset_20260401--configs--web_search"></a>
### Nested Schema for `tools.agent_toolset_20260401.configs.web_search`

Read-Only:

- `allowed_domains` (List of String)
- `blocked_domains` (List of String)
- `enabled` (Boolean)
- `permission_policy` (Attributes) Permission policy for tool execution. (see [below for nested schema](#nestedatt--tools--agent_toolset_20260401--configs--web_search--permission_policy))
- `user_location` (Attributes) Approximate user location for search result localization. (see [below for nested schema](#nestedatt--tools--agent_toolset_20260401--configs--web_search--user_location))

<a id="nestedatt--tools--agent_toolset_20260401--configs--web_search--permission_policy"></a>
### Nested Schema for `tools.agent_toolset_20260401.configs.web_search.permission_policy`

Read-Only:

- `always_allow` (Attributes) (see [below for nested schema](#nestedatt--tools--agent_toolset_20260401--configs--web_search--permission_policy--always_allow))
- `always_ask` (Attributes) (see [below for nested schema](#nestedatt--tools--agent_toolset_20260401--configs--web_search--permission_policy--always_ask))
- `auto` (Attributes) (see [below for nested schema](#nestedatt--tools--agent_toolset_20260401--configs--web_search--permission_policy--auto))

<a id="nestedatt--tools--agent_toolset_20260401--configs--web_search--permission_policy--always_allow"></a>
### Nested Schema for `tools.agent_toolset_20260401.configs.web_search.permission_policy.always_allow`


<a id="nestedatt--tools--agent_toolset_20260401--configs--web_search--permission_policy--always_ask"></a>
### Nested Schema for `tools.agent_toolset_20260401.configs.web_search.permission_policy.always_ask`


<a id="nestedatt--tools--agent_toolset_20260401--configs--web_search--permission_policy--auto"></a>
### Nested Schema for `tools.agent_toolset_20260401.configs.web_search.permission_policy.auto`



<a id="nestedatt--tools--agent_toolset_20260401--configs--web_search--user_location"></a>
### Nested Schema for `tools.agent_toolset_20260401.configs.web_search.user_location`

Read-Only:

- `city` (String) City name.
- `country` (String) Two-letter ISO 3166-1 country code, uppercase.
- `region` (String) Region or state name.
- `timezone` (String) IANA timezone identifier, e.g. "America/Los_Angeles".



<a id="nestedatt--tools--agent_toolset_20260401--configs--write"></a>
### Nested Schema for `tools.agent_toolset_20260401.configs.write`

Read-Only:

- `enabled` (Boolean)
- `permission_policy` (Attributes) Permission policy for tool execution. (see [below for nested schema](#nestedatt--tools--agent_toolset_20260401--configs--write--permission_policy))

<a id="nestedatt--tools--agent_toolset_20260401--configs--write--permission_policy"></a>
### Nested Schema for `tools.agent_toolset_20260401.configs.write.permission_policy`

Read-Only:

- `always_allow` (Attributes) (see [below for nested schema](#nestedatt--tools--agent_toolset_20260401--configs--write--permission_policy--always_allow))
- `always_ask` (Attributes) (see [below for nested schema](#nestedatt--tools--agent_toolset_20260401--configs--write--permission_policy--always_ask))
- `auto` (Attributes) (see [below for nested schema](#nestedatt--tools--agent_toolset_20260401--configs--write--permission_policy--auto))

<a id="nestedatt--tools--agent_toolset_20260401--configs--write--permission_policy--always_allow"></a>
### Nested Schema for `tools.agent_toolset_20260401.configs.write.permission_policy.always_allow`


<a id="nestedatt--tools--agent_toolset_20260401--configs--write--permission_policy--always_ask"></a>
### Nested Schema for `tools.agent_toolset_20260401.configs.write.permission_policy.always_ask`


<a id="nestedatt--tools--agent_toolset_20260401--configs--write--permission_policy--auto"></a>
### Nested Schema for `tools.agent_toolset_20260401.configs.write.permission_policy.auto`





<a id="nestedatt--tools--agent_toolset_20260401--default_config"></a>
### Nested Schema for `tools.agent_toolset_20260401.default_config`

Read-Only:

- `enabled` (Boolean)
- `permission_policy` (Attributes) Permission policy for tool execution. (see [below for nested schema](#nestedatt--tools--agent_toolset_20260401--default_config--permission_policy))

<a id="nestedatt--tools--agent_toolset_20260401--default_config--permission_policy"></a>
### Nested Schema for `tools.agent_toolset_20260401.default_config.permission_policy`

Read-Only:

- `always_allow` (Attributes) (see [below for nested schema](#nestedatt--tools--agent_toolset_20260401--default_config--permission_policy--always_allow))
- `always_ask` (Attributes) (see [below for nested schema](#nestedatt--tools--agent_toolset_20260401--default_config--permission_policy--always_ask))
- `auto` (Attributes) (see [below for nested schema](#nestedatt--tools--agent_toolset_20260401--default_config--permission_policy--auto))

<a id="nestedatt--tools--agent_toolset_20260401--default_config--permission_policy--always_allow"></a>
### Nested Schema for `tools.agent_toolset_20260401.default_config.permission_policy.always_allow`


<a id="nestedatt--tools--agent_toolset_20260401--default_config--permission_policy--always_ask"></a>
### Nested Schema for `tools.agent_toolset_20260401.default_config.permission_policy.always_ask`


<a id="nestedatt--tools--agent_toolset_20260401--default_config--permission_policy--auto"></a>
### Nested Schema for `tools.agent_toolset_20260401.default_config.permission_policy.auto`





<a id="nestedatt--tools--custom"></a>
### Nested Schema for `tools.custom`

Read-Only:

- `description` (String)
- `input_schema` (String) JSON Schema for custom tool input parameters.
- `name` (String)
- `permission_policy` (Attributes) Permission policy for this tool. Can be absent when none was set, which means always_allow. (see [below for nested schema](#nestedatt--tools--custom--permission_policy))

<a id="nestedatt--tools--custom--permission_policy"></a>
### Nested Schema for `tools.custom.permission_policy`

Read-Only:

- `always_allow` (Attributes) (see [below for nested schema](#nestedatt--tools--custom--permission_policy--always_allow))
- `always_ask` (Attributes) (see [below for nested schema](#nestedatt--tools--custom--permission_policy--always_ask))
- `auto` (Attributes) (see [below for nested schema](#nestedatt--tools--custom--permission_policy--auto))

<a id="nestedatt--tools--custom--permission_policy--always_allow"></a>
### Nested Schema for `tools.custom.permission_policy.always_allow`


<a id="nestedatt--tools--custom--permission_policy--always_ask"></a>
### Nested Schema for `tools.custom.permission_policy.always_ask`


<a id="nestedatt--tools--custom--permission_policy--auto"></a>
### Nested Schema for `tools.custom.permission_policy.auto`




<a id="nestedatt--tools--mcp_toolset"></a>
### Nested Schema for `tools.mcp_toolset`

Read-Only:

- `configs` (Attributes List) (see [below for nested schema](#nestedatt--tools--mcp_toolset--configs))
- `default_config` (Attributes) Resolved default configuration for all tools from an MCP server. (see [below for nested schema](#nestedatt--tools--mcp_toolset--default_config))
- `mcp_server_name` (String)

<a id="nestedatt--tools--mcp_toolset--configs"></a>
### Nested Schema for `tools.mcp_toolset.configs`

Read-Only:

- `enabled` (Boolean)
- `name` (String)
- `permission_policy` (Attributes) Permission policy for tool execution. (see [below for nested schema](#nestedatt--tools--mcp_toolset--configs--permission_policy))

<a id="nestedatt--tools--mcp_toolset--configs--permission_policy"></a>
### Nested Schema for `tools.mcp_toolset.configs.permission_policy`

Read-Only:

- `always_allow` (Attributes) (see [below for nested schema](#nestedatt--tools--mcp_toolset--configs--permission_policy--always_allow))
- `always_ask` (Attributes) (see [below for nested schema](#nestedatt--tools--mcp_toolset--configs--permission_policy--always_ask))
- `auto` (Attributes) (see [below for nested schema](#nestedatt--tools--mcp_toolset--configs--permission_policy--auto))

<a id="nestedatt--tools--mcp_toolset--configs--permission_policy--always_allow"></a>
### Nested Schema for `tools.mcp_toolset.configs.permission_policy.always_allow`


<a id="nestedatt--tools--mcp_toolset--configs--permission_policy--always_ask"></a>
### Nested Schema for `tools.mcp_toolset.configs.permission_policy.always_ask`


<a id="nestedatt--tools--mcp_toolset--configs--permission_policy--auto"></a>
### Nested Schema for `tools.mcp_toolset.configs.permission_policy.auto`




<a id="nestedatt--tools--mcp_toolset--default_config"></a>
### Nested Schema for `tools.mcp_toolset.default_config`

Read-Only:

- `enabled` (Boolean)
- `permission_policy` (Attributes) Permission policy for tool execution. (see [below for nested schema](#nestedatt--tools--mcp_toolset--default_config--permission_policy))

<a id="nestedatt--tools--mcp_toolset--default_config--permission_policy"></a>
### Nested Schema for `tools.mcp_toolset.default_config.permission_policy`

Read-Only:

- `always_allow` (Attributes) (see [below for nested schema](#nestedatt--tools--mcp_toolset--default_config--permission_policy--always_allow))
- `always_ask` (Attributes) (see [below for nested schema](#nestedatt--tools--mcp_toolset--default_config--permission_policy--always_ask))
- `auto` (Attributes) (see [below for nested schema](#nestedatt--tools--mcp_toolset--default_config--permission_policy--auto))

<a id="nestedatt--tools--mcp_toolset--default_config--permission_policy--always_allow"></a>
### Nested Schema for `tools.mcp_toolset.default_config.permission_policy.always_allow`


<a id="nestedatt--tools--mcp_toolset--default_config--permission_policy--always_ask"></a>
### Nested Schema for `tools.mcp_toolset.default_config.permission_policy.always_ask`


<a id="nestedatt--tools--mcp_toolset--default_config--permission_policy--auto"></a>
### Nested Schema for `tools.mcp_toolset.default_config.permission_policy.auto`
