---
# generated by https://github.com/hashicorp/terraform-plugin-docs
page_title: "anthropic_beta_agents Data Source - Anthropic"
subcategory: ""
description: |-
  
---

# anthropic_beta_agents (Data Source)





<!-- schema generated by tfplugindocs -->
## Schema

### Optional

- `betas` (List of String) Values to send in the `anthropic-beta` header, in addition to `managed-agents-2026-04-01` (always sent) and the provider's `betas`.
- `created_at_gte` (String) Return agents created at or after this time (inclusive).
- `created_at_lte` (String) Return agents created at or before this time (inclusive).
- `include_archived` (Boolean) Include archived agents in results. Defaults to false.
- `max_items` (Number) Maximum number of items to fetch. If unset or 0, all items are fetched.

### Read-Only

- `items` (Attributes List) The items returned by the data source (see [below for nested schema](#nestedatt--items))

<a id="nestedatt--items"></a>
### Nested Schema for `items`

Read-Only:

- `archived_at` (String) When the agent was archived. Null if not archived.
- `created_at` (String) A timestamp in RFC 3339 format
- `description` (String)
- `execution_identity` (Attributes) Execution principal for runs of this agent. Always present; `{"type": "service_account"}` when runs carry no customer-named principal. (see [below for nested schema](#nestedatt--items--execution_identity))
- `id` (String)
- `mcp_servers` (Attributes List) (see [below for nested schema](#nestedatt--items--mcp_servers))
- `metadata` (Map of String)
- `model` (Attributes) Model identifier and configuration. (see [below for nested schema](#nestedatt--items--model))
- `multiagent` (Attributes) Multiagent orchestration configuration. Null when the agent is single-threaded. (see [below for nested schema](#nestedatt--items--multiagent))
- `name` (String)
- `skills` (Attributes List) (see [below for nested schema](#nestedatt--items--skills))
- `system` (String)
- `tools` (Attributes List) (see [below for nested schema](#nestedatt--items--tools))
- `updated_at` (String) A timestamp in RFC 3339 format
- `version` (Number) The agent's current version. Starts at 1 and increments when the agent is modified.

<a id="nestedatt--items--execution_identity"></a>
### Nested Schema for `items.execution_identity`

Read-Only:

- `aws_role` (Attributes) (see [below for nested schema](#nestedatt--items--execution_identity--aws_role))
- `service_account` (Attributes) (see [below for nested schema](#nestedatt--items--execution_identity--service_account))

<a id="nestedatt--items--execution_identity--aws_role"></a>
### Nested Schema for `items.execution_identity.aws_role`

Read-Only:

- `role_arn` (String) The IAM role's ARN.


<a id="nestedatt--items--execution_identity--service_account"></a>
### Nested Schema for `items.execution_identity.service_account`



<a id="nestedatt--items--mcp_servers"></a>
### Nested Schema for `items.mcp_servers`

Read-Only:

- `url` (Attributes) (see [below for nested schema](#nestedatt--items--mcp_servers--url))

<a id="nestedatt--items--mcp_servers--url"></a>
### Nested Schema for `items.mcp_servers.url`

Read-Only:

- `name` (String)
- `url` (String, Sensitive)



<a id="nestedatt--items--model"></a>
### Nested Schema for `items.model`

Read-Only:

- `effort` (Attributes) How hard Claude works on each inference call. One of `low`, `medium`, `high`, `xhigh`, `max`. Always present; resolved to the per-model default at save time when not supplied. (see [below for nested schema](#nestedatt--items--model--effort))
- `id` (String) The model that will power your agent.

See [models](https://docs.anthropic.com/en/docs/models-overview) for additional details and options.
- `inference_geo` (String) Geographic region for model inference. When unset, requests fall through to the workspace's default_inference_geo.
- `speed` (String) Inference speed mode. `fast` provides significantly faster output token generation at premium pricing. Defaults to `standard`. Not all models support `fast`; invalid combinations are rejected at create time.
Available values: "standard", "fast".

<a id="nestedatt--items--model--effort"></a>
### Nested Schema for `items.model.effort`

Read-Only:

- `high` (Attributes) (see [below for nested schema](#nestedatt--items--model--effort--high))
- `low` (Attributes) (see [below for nested schema](#nestedatt--items--model--effort--low))
- `max` (Attributes) (see [below for nested schema](#nestedatt--items--model--effort--max))
- `medium` (Attributes) (see [below for nested schema](#nestedatt--items--model--effort--medium))
- `xhigh` (Attributes) (see [below for nested schema](#nestedatt--items--model--effort--xhigh))

<a id="nestedatt--items--model--effort--high"></a>
### Nested Schema for `items.model.effort.high`


<a id="nestedatt--items--model--effort--low"></a>
### Nested Schema for `items.model.effort.low`


<a id="nestedatt--items--model--effort--max"></a>
### Nested Schema for `items.model.effort.max`


<a id="nestedatt--items--model--effort--medium"></a>
### Nested Schema for `items.model.effort.medium`


<a id="nestedatt--items--model--effort--xhigh"></a>
### Nested Schema for `items.model.effort.xhigh`




<a id="nestedatt--items--multiagent"></a>
### Nested Schema for `items.multiagent`

Read-Only:

- `coordinator` (Attributes) (see [below for nested schema](#nestedatt--items--multiagent--coordinator))
- `multiagent_20261001` (Attributes) (see [below for nested schema](#nestedatt--items--multiagent--multiagent_20261001))

<a id="nestedatt--items--multiagent--coordinator"></a>
### Nested Schema for `items.multiagent.coordinator`

Read-Only:

- `agents` (Attributes List) Agents the coordinator may spawn as session threads, each resolved to a specific version. (see [below for nested schema](#nestedatt--items--multiagent--coordinator--agents))

<a id="nestedatt--items--multiagent--coordinator--agents"></a>
### Nested Schema for `items.multiagent.coordinator.agents`

Read-Only:

- `advisor` (Attributes) (see [below for nested schema](#nestedatt--items--multiagent--coordinator--agents--advisor))
- `agent` (Attributes) (see [below for nested schema](#nestedatt--items--multiagent--coordinator--agents--agent))

<a id="nestedatt--items--multiagent--coordinator--agents--advisor"></a>
### Nested Schema for `items.multiagent.coordinator.agents.advisor`

Read-Only:

- `model` (String) The advisor model id.


<a id="nestedatt--items--multiagent--coordinator--agents--agent"></a>
### Nested Schema for `items.multiagent.coordinator.agents.agent`

Read-Only:

- `id` (String)
- `version` (Number)




<a id="nestedatt--items--multiagent--multiagent_20261001"></a>
### Nested Schema for `items.multiagent.multiagent_20261001`

Read-Only:

- `advisor` (Attributes) Whether the session's primary thread can consult an advisor model. (see [below for nested schema](#nestedatt--items--multiagent--multiagent_20261001--advisor))
- `subagents` (Attributes) Whether the agent can spawn session threads. (see [below for nested schema](#nestedatt--items--multiagent--multiagent_20261001--subagents))
- `workflows` (Attributes) Whether the agent can start workflow runs. (see [below for nested schema](#nestedatt--items--multiagent--multiagent_20261001--workflows))

<a id="nestedatt--items--multiagent--multiagent_20261001--advisor"></a>
### Nested Schema for `items.multiagent.multiagent_20261001.advisor`

Read-Only:

- `disabled` (Attributes) (see [below for nested schema](#nestedatt--items--multiagent--multiagent_20261001--advisor--disabled))
- `enabled` (Attributes) (see [below for nested schema](#nestedatt--items--multiagent--multiagent_20261001--advisor--enabled))

<a id="nestedatt--items--multiagent--multiagent_20261001--advisor--disabled"></a>
### Nested Schema for `items.multiagent.multiagent_20261001.advisor.disabled`


<a id="nestedatt--items--multiagent--multiagent_20261001--advisor--enabled"></a>
### Nested Schema for `items.multiagent.multiagent_20261001.advisor.enabled`

Read-Only:

- `model` (String) The advisor model id.



<a id="nestedatt--items--multiagent--multiagent_20261001--subagents"></a>
### Nested Schema for `items.multiagent.multiagent_20261001.subagents`

Read-Only:

- `disabled` (Attributes) (see [below for nested schema](#nestedatt--items--multiagent--multiagent_20261001--subagents--disabled))
- `enabled` (Attributes) (see [below for nested schema](#nestedatt--items--multiagent--multiagent_20261001--subagents--enabled))

<a id="nestedatt--items--multiagent--multiagent_20261001--subagents--disabled"></a>
### Nested Schema for `items.multiagent.multiagent_20261001.subagents.disabled`


<a id="nestedatt--items--multiagent--multiagent_20261001--subagents--enabled"></a>
### Nested Schema for `items.multiagent.multiagent_20261001.subagents.enabled`

Read-Only:

- `inline_agents` (Attributes) Whether the agent can define inline agents, which are not saved, when it spawns session threads. (see [below for nested schema](#nestedatt--items--multiagent--multiagent_20261001--subagents--enabled--inline_agents))
- `predefined_agents` (Attributes List) Predefined agents, which are saved agents that this agent can spawn as session threads, each resolved to a specific version. (see [below for nested schema](#nestedatt--items--multiagent--multiagent_20261001--subagents--enabled--predefined_agents))

<a id="nestedatt--items--multiagent--multiagent_20261001--subagents--enabled--inline_agents"></a>
### Nested Schema for `items.multiagent.multiagent_20261001.subagents.enabled.inline_agents`

Read-Only:

- `disabled` (Attributes) (see [below for nested schema](#nestedatt--items--multiagent--multiagent_20261001--subagents--enabled--inline_agents--disabled))
- `enabled` (Attributes) (see [below for nested schema](#nestedatt--items--multiagent--multiagent_20261001--subagents--enabled--inline_agents--enabled))

<a id="nestedatt--items--multiagent--multiagent_20261001--subagents--enabled--inline_agents--disabled"></a>
### Nested Schema for `items.multiagent.multiagent_20261001.subagents.enabled.inline_agents.disabled`


<a id="nestedatt--items--multiagent--multiagent_20261001--subagents--enabled--inline_agents--enabled"></a>
### Nested Schema for `items.multiagent.multiagent_20261001.subagents.enabled.inline_agents.enabled`



<a id="nestedatt--items--multiagent--multiagent_20261001--subagents--enabled--predefined_agents"></a>
### Nested Schema for `items.multiagent.multiagent_20261001.subagents.enabled.predefined_agents`

Read-Only:

- `id` (String)
- `version` (Number)




<a id="nestedatt--items--multiagent--multiagent_20261001--workflows"></a>
### Nested Schema for `items.multiagent.multiagent_20261001.workflows`

Read-Only:

- `disabled` (Attributes) (see [below for nested schema](#nestedatt--items--multiagent--multiagent_20261001--workflows--disabled))
- `enabled` (Attributes) (see [below for nested schema](#nestedatt--items--multiagent--multiagent_20261001--workflows--enabled))

<a id="nestedatt--items--multiagent--multiagent_20261001--workflows--disabled"></a>
### Nested Schema for `items.multiagent.multiagent_20261001.workflows.disabled`


<a id="nestedatt--items--multiagent--multiagent_20261001--workflows--enabled"></a>
### Nested Schema for `items.multiagent.multiagent_20261001.workflows.enabled`

Read-Only:

- `inline_agents` (Attributes) Whether a run's plan can define inline agents, which are not saved. (see [below for nested schema](#nestedatt--items--multiagent--multiagent_20261001--workflows--enabled--inline_agents))
- `predefined_agents` (Attributes List) Predefined agents, which are saved agents that a run's plan can use, each resolved to a specific version. (see [below for nested schema](#nestedatt--items--multiagent--multiagent_20261001--workflows--enabled--predefined_agents))

<a id="nestedatt--items--multiagent--multiagent_20261001--workflows--enabled--inline_agents"></a>
### Nested Schema for `items.multiagent.multiagent_20261001.workflows.enabled.inline_agents`

Read-Only:

- `disabled` (Attributes) (see [below for nested schema](#nestedatt--items--multiagent--multiagent_20261001--workflows--enabled--inline_agents--disabled))
- `enabled` (Attributes) (see [below for nested schema](#nestedatt--items--multiagent--multiagent_20261001--workflows--enabled--inline_agents--enabled))

<a id="nestedatt--items--multiagent--multiagent_20261001--workflows--enabled--inline_agents--disabled"></a>
### Nested Schema for `items.multiagent.multiagent_20261001.workflows.enabled.inline_agents.disabled`


<a id="nestedatt--items--multiagent--multiagent_20261001--workflows--enabled--inline_agents--enabled"></a>
### Nested Schema for `items.multiagent.multiagent_20261001.workflows.enabled.inline_agents.enabled`



<a id="nestedatt--items--multiagent--multiagent_20261001--workflows--enabled--predefined_agents"></a>
### Nested Schema for `items.multiagent.multiagent_20261001.workflows.enabled.predefined_agents`

Read-Only:

- `id` (String)
- `version` (Number)






<a id="nestedatt--items--skills"></a>
### Nested Schema for `items.skills`

Read-Only:

- `anthropic` (Attributes) (see [below for nested schema](#nestedatt--items--skills--anthropic))
- `custom` (Attributes) (see [below for nested schema](#nestedatt--items--skills--custom))

<a id="nestedatt--items--skills--anthropic"></a>
### Nested Schema for `items.skills.anthropic`

Read-Only:

- `skill_id` (String)
- `version` (String)


<a id="nestedatt--items--skills--custom"></a>
### Nested Schema for `items.skills.custom`

Read-Only:

- `skill_id` (String)
- `version` (String)



<a id="nestedatt--items--tools"></a>
### Nested Schema for `items.tools`

Read-Only:

- `agent_toolset_20260401` (Attributes) (see [below for nested schema](#nestedatt--items--tools--agent_toolset_20260401))
- `custom` (Attributes) (see [below for nested schema](#nestedatt--items--tools--custom))
- `mcp_toolset` (Attributes) (see [below for nested schema](#nestedatt--items--tools--mcp_toolset))

<a id="nestedatt--items--tools--agent_toolset_20260401"></a>
### Nested Schema for `items.tools.agent_toolset_20260401`

Read-Only:

- `configs` (Attributes List) (see [below for nested schema](#nestedatt--items--tools--agent_toolset_20260401--configs))
- `default_config` (Attributes) Resolved default configuration for agent tools. (see [below for nested schema](#nestedatt--items--tools--agent_toolset_20260401--default_config))

<a id="nestedatt--items--tools--agent_toolset_20260401--configs"></a>
### Nested Schema for `items.tools.agent_toolset_20260401.configs`

Read-Only:

- `bash` (Attributes) (see [below for nested schema](#nestedatt--items--tools--agent_toolset_20260401--configs--bash))
- `edit` (Attributes) (see [below for nested schema](#nestedatt--items--tools--agent_toolset_20260401--configs--edit))
- `glob` (Attributes) (see [below for nested schema](#nestedatt--items--tools--agent_toolset_20260401--configs--glob))
- `grep` (Attributes) (see [below for nested schema](#nestedatt--items--tools--agent_toolset_20260401--configs--grep))
- `read` (Attributes) (see [below for nested schema](#nestedatt--items--tools--agent_toolset_20260401--configs--read))
- `web_fetch` (Attributes) (see [below for nested schema](#nestedatt--items--tools--agent_toolset_20260401--configs--web_fetch))
- `web_search` (Attributes) (see [below for nested schema](#nestedatt--items--tools--agent_toolset_20260401--configs--web_search))
- `write` (Attributes) (see [below for nested schema](#nestedatt--items--tools--agent_toolset_20260401--configs--write))

<a id="nestedatt--items--tools--agent_toolset_20260401--configs--bash"></a>
### Nested Schema for `items.tools.agent_toolset_20260401.configs.bash`

Read-Only:

- `enabled` (Boolean)
- `permission_policy` (Attributes) Permission policy for tool execution. (see [below for nested schema](#nestedatt--items--tools--agent_toolset_20260401--configs--bash--permission_policy))

<a id="nestedatt--items--tools--agent_toolset_20260401--configs--bash--permission_policy"></a>
### Nested Schema for `items.tools.agent_toolset_20260401.configs.bash.permission_policy`

Read-Only:

- `always_allow` (Attributes) (see [below for nested schema](#nestedatt--items--tools--agent_toolset_20260401--configs--bash--permission_policy--always_allow))
- `always_ask` (Attributes) (see [below for nested schema](#nestedatt--items--tools--agent_toolset_20260401--configs--bash--permission_policy--always_ask))
- `auto` (Attributes) (see [below for nested schema](#nestedatt--items--tools--agent_toolset_20260401--configs--bash--permission_policy--auto))

<a id="nestedatt--items--tools--agent_toolset_20260401--configs--bash--permission_policy--always_allow"></a>
### Nested Schema for `items.tools.agent_toolset_20260401.configs.bash.permission_policy.always_allow`


<a id="nestedatt--items--tools--agent_toolset_20260401--configs--bash--permission_policy--always_ask"></a>
### Nested Schema for `items.tools.agent_toolset_20260401.configs.bash.permission_policy.always_ask`


<a id="nestedatt--items--tools--agent_toolset_20260401--configs--bash--permission_policy--auto"></a>
### Nested Schema for `items.tools.agent_toolset_20260401.configs.bash.permission_policy.auto`




<a id="nestedatt--items--tools--agent_toolset_20260401--configs--edit"></a>
### Nested Schema for `items.tools.agent_toolset_20260401.configs.edit`

Read-Only:

- `enabled` (Boolean)
- `permission_policy` (Attributes) Permission policy for tool execution. (see [below for nested schema](#nestedatt--items--tools--agent_toolset_20260401--configs--edit--permission_policy))

<a id="nestedatt--items--tools--agent_toolset_20260401--configs--edit--permission_policy"></a>
### Nested Schema for `items.tools.agent_toolset_20260401.configs.edit.permission_policy`

Read-Only:

- `always_allow` (Attributes) (see [below for nested schema](#nestedatt--items--tools--agent_toolset_20260401--configs--edit--permission_policy--always_allow))
- `always_ask` (Attributes) (see [below for nested schema](#nestedatt--items--tools--agent_toolset_20260401--configs--edit--permission_policy--always_ask))
- `auto` (Attributes) (see [below for nested schema](#nestedatt--items--tools--agent_toolset_20260401--configs--edit--permission_policy--auto))

<a id="nestedatt--items--tools--agent_toolset_20260401--configs--edit--permission_policy--always_allow"></a>
### Nested Schema for `items.tools.agent_toolset_20260401.configs.edit.permission_policy.always_allow`


<a id="nestedatt--items--tools--agent_toolset_20260401--configs--edit--permission_policy--always_ask"></a>
### Nested Schema for `items.tools.agent_toolset_20260401.configs.edit.permission_policy.always_ask`


<a id="nestedatt--items--tools--agent_toolset_20260401--configs--edit--permission_policy--auto"></a>
### Nested Schema for `items.tools.agent_toolset_20260401.configs.edit.permission_policy.auto`




<a id="nestedatt--items--tools--agent_toolset_20260401--configs--glob"></a>
### Nested Schema for `items.tools.agent_toolset_20260401.configs.glob`

Read-Only:

- `enabled` (Boolean)
- `permission_policy` (Attributes) Permission policy for tool execution. (see [below for nested schema](#nestedatt--items--tools--agent_toolset_20260401--configs--glob--permission_policy))

<a id="nestedatt--items--tools--agent_toolset_20260401--configs--glob--permission_policy"></a>
### Nested Schema for `items.tools.agent_toolset_20260401.configs.glob.permission_policy`

Read-Only:

- `always_allow` (Attributes) (see [below for nested schema](#nestedatt--items--tools--agent_toolset_20260401--configs--glob--permission_policy--always_allow))
- `always_ask` (Attributes) (see [below for nested schema](#nestedatt--items--tools--agent_toolset_20260401--configs--glob--permission_policy--always_ask))
- `auto` (Attributes) (see [below for nested schema](#nestedatt--items--tools--agent_toolset_20260401--configs--glob--permission_policy--auto))

<a id="nestedatt--items--tools--agent_toolset_20260401--configs--glob--permission_policy--always_allow"></a>
### Nested Schema for `items.tools.agent_toolset_20260401.configs.glob.permission_policy.always_allow`


<a id="nestedatt--items--tools--agent_toolset_20260401--configs--glob--permission_policy--always_ask"></a>
### Nested Schema for `items.tools.agent_toolset_20260401.configs.glob.permission_policy.always_ask`


<a id="nestedatt--items--tools--agent_toolset_20260401--configs--glob--permission_policy--auto"></a>
### Nested Schema for `items.tools.agent_toolset_20260401.configs.glob.permission_policy.auto`




<a id="nestedatt--items--tools--agent_toolset_20260401--configs--grep"></a>
### Nested Schema for `items.tools.agent_toolset_20260401.configs.grep`

Read-Only:

- `enabled` (Boolean)
- `permission_policy` (Attributes) Permission policy for tool execution. (see [below for nested schema](#nestedatt--items--tools--agent_toolset_20260401--configs--grep--permission_policy))

<a id="nestedatt--items--tools--agent_toolset_20260401--configs--grep--permission_policy"></a>
### Nested Schema for `items.tools.agent_toolset_20260401.configs.grep.permission_policy`

Read-Only:

- `always_allow` (Attributes) (see [below for nested schema](#nestedatt--items--tools--agent_toolset_20260401--configs--grep--permission_policy--always_allow))
- `always_ask` (Attributes) (see [below for nested schema](#nestedatt--items--tools--agent_toolset_20260401--configs--grep--permission_policy--always_ask))
- `auto` (Attributes) (see [below for nested schema](#nestedatt--items--tools--agent_toolset_20260401--configs--grep--permission_policy--auto))

<a id="nestedatt--items--tools--agent_toolset_20260401--configs--grep--permission_policy--always_allow"></a>
### Nested Schema for `items.tools.agent_toolset_20260401.configs.grep.permission_policy.always_allow`


<a id="nestedatt--items--tools--agent_toolset_20260401--configs--grep--permission_policy--always_ask"></a>
### Nested Schema for `items.tools.agent_toolset_20260401.configs.grep.permission_policy.always_ask`


<a id="nestedatt--items--tools--agent_toolset_20260401--configs--grep--permission_policy--auto"></a>
### Nested Schema for `items.tools.agent_toolset_20260401.configs.grep.permission_policy.auto`




<a id="nestedatt--items--tools--agent_toolset_20260401--configs--read"></a>
### Nested Schema for `items.tools.agent_toolset_20260401.configs.read`

Read-Only:

- `enabled` (Boolean)
- `permission_policy` (Attributes) Permission policy for tool execution. (see [below for nested schema](#nestedatt--items--tools--agent_toolset_20260401--configs--read--permission_policy))

<a id="nestedatt--items--tools--agent_toolset_20260401--configs--read--permission_policy"></a>
### Nested Schema for `items.tools.agent_toolset_20260401.configs.read.permission_policy`

Read-Only:

- `always_allow` (Attributes) (see [below for nested schema](#nestedatt--items--tools--agent_toolset_20260401--configs--read--permission_policy--always_allow))
- `always_ask` (Attributes) (see [below for nested schema](#nestedatt--items--tools--agent_toolset_20260401--configs--read--permission_policy--always_ask))
- `auto` (Attributes) (see [below for nested schema](#nestedatt--items--tools--agent_toolset_20260401--configs--read--permission_policy--auto))

<a id="nestedatt--items--tools--agent_toolset_20260401--configs--read--permission_policy--always_allow"></a>
### Nested Schema for `items.tools.agent_toolset_20260401.configs.read.permission_policy.always_allow`


<a id="nestedatt--items--tools--agent_toolset_20260401--configs--read--permission_policy--always_ask"></a>
### Nested Schema for `items.tools.agent_toolset_20260401.configs.read.permission_policy.always_ask`


<a id="nestedatt--items--tools--agent_toolset_20260401--configs--read--permission_policy--auto"></a>
### Nested Schema for `items.tools.agent_toolset_20260401.configs.read.permission_policy.auto`




<a id="nestedatt--items--tools--agent_toolset_20260401--configs--web_fetch"></a>
### Nested Schema for `items.tools.agent_toolset_20260401.configs.web_fetch`

Read-Only:

- `allowed_domains` (List of String)
- `blocked_domains` (List of String)
- `enabled` (Boolean)
- `max_content_tokens` (Number)
- `permission_policy` (Attributes) Permission policy for tool execution. (see [below for nested schema](#nestedatt--items--tools--agent_toolset_20260401--configs--web_fetch--permission_policy))
- `url_sources` (Attributes) Which sources contribute URLs the tool may fetch, always in the object form. Null when not set, which allows every source. (see [below for nested schema](#nestedatt--items--tools--agent_toolset_20260401--configs--web_fetch--url_sources))

<a id="nestedatt--items--tools--agent_toolset_20260401--configs--web_fetch--permission_policy"></a>
### Nested Schema for `items.tools.agent_toolset_20260401.configs.web_fetch.permission_policy`

Read-Only:

- `always_allow` (Attributes) (see [below for nested schema](#nestedatt--items--tools--agent_toolset_20260401--configs--web_fetch--permission_policy--always_allow))
- `always_ask` (Attributes) (see [below for nested schema](#nestedatt--items--tools--agent_toolset_20260401--configs--web_fetch--permission_policy--always_ask))
- `auto` (Attributes) (see [below for nested schema](#nestedatt--items--tools--agent_toolset_20260401--configs--web_fetch--permission_policy--auto))

<a id="nestedatt--items--tools--agent_toolset_20260401--configs--web_fetch--permission_policy--always_allow"></a>
### Nested Schema for `items.tools.agent_toolset_20260401.configs.web_fetch.permission_policy.always_allow`


<a id="nestedatt--items--tools--agent_toolset_20260401--configs--web_fetch--permission_policy--always_ask"></a>
### Nested Schema for `items.tools.agent_toolset_20260401.configs.web_fetch.permission_policy.always_ask`


<a id="nestedatt--items--tools--agent_toolset_20260401--configs--web_fetch--permission_policy--auto"></a>
### Nested Schema for `items.tools.agent_toolset_20260401.configs.web_fetch.permission_policy.auto`



<a id="nestedatt--items--tools--agent_toolset_20260401--configs--web_fetch--url_sources"></a>
### Nested Schema for `items.tools.agent_toolset_20260401.configs.web_fetch.url_sources`

Read-Only:

- `client_tool_results` (Attributes) Which custom tools' results contribute URLs that may be fetched. Null when not set, which allows every custom tool's results. (see [below for nested schema](#nestedatt--items--tools--agent_toolset_20260401--configs--web_fetch--url_sources--client_tool_results))
- `server_tool_results` (Attributes) Which of the web_search and web_fetch tools' results contribute URLs that may be fetched. Null when not set, which allows both. (see [below for nested schema](#nestedatt--items--tools--agent_toolset_20260401--configs--web_fetch--url_sources--server_tool_results))
- `user_input` (Attributes) Whether URLs in the text of user messages may be fetched. Null when not set, which allows them. (see [below for nested schema](#nestedatt--items--tools--agent_toolset_20260401--configs--web_fetch--url_sources--user_input))

<a id="nestedatt--items--tools--agent_toolset_20260401--configs--web_fetch--url_sources--client_tool_results"></a>
### Nested Schema for `items.tools.agent_toolset_20260401.configs.web_fetch.url_sources.client_tool_results`

Read-Only:

- `all` (Attributes) (see [below for nested schema](#nestedatt--items--tools--agent_toolset_20260401--configs--web_fetch--url_sources--client_tool_results--all))
- `except` (Attributes) (see [below for nested schema](#nestedatt--items--tools--agent_toolset_20260401--configs--web_fetch--url_sources--client_tool_results--except))
- `none` (Attributes) (see [below for nested schema](#nestedatt--items--tools--agent_toolset_20260401--configs--web_fetch--url_sources--client_tool_results--none))
- `only` (Attributes) (see [below for nested schema](#nestedatt--items--tools--agent_toolset_20260401--configs--web_fetch--url_sources--client_tool_results--only))

<a id="nestedatt--items--tools--agent_toolset_20260401--configs--web_fetch--url_sources--client_tool_results--all"></a>
### Nested Schema for `items.tools.agent_toolset_20260401.configs.web_fetch.url_sources.client_tool_results.all`


<a id="nestedatt--items--tools--agent_toolset_20260401--configs--web_fetch--url_sources--client_tool_results--except"></a>
### Nested Schema for `items.tools.agent_toolset_20260401.configs.web_fetch.url_sources.client_tool_results.except`

Read-Only:

- `tools` (Attributes List) The tools whose results do not contribute. Between 1 and 128 entries, each with a different name. An empty list is rejected; use "all" to leave out no tool's results. (see [below for nested schema](#nestedatt--items--tools--agent_toolset_20260401--configs--web_fetch--url_sources--client_tool_results--except--tools))

<a id="nestedatt--items--tools--agent_toolset_20260401--configs--web_fetch--url_sources--client_tool_results--except--tools"></a>
### Nested Schema for `items.tools.agent_toolset_20260401.configs.web_fetch.url_sources.client_tool_results.except.tools`

Read-Only:

- `name` (String) Name of the tool. Compared exactly, so upper and lower case letters are different.



<a id="nestedatt--items--tools--agent_toolset_20260401--configs--web_fetch--url_sources--client_tool_results--none"></a>
### Nested Schema for `items.tools.agent_toolset_20260401.configs.web_fetch.url_sources.client_tool_results.none`


<a id="nestedatt--items--tools--agent_toolset_20260401--configs--web_fetch--url_sources--client_tool_results--only"></a>
### Nested Schema for `items.tools.agent_toolset_20260401.configs.web_fetch.url_sources.client_tool_results.only`

Read-Only:

- `tools` (Attributes List) The tools whose results contribute. Between 1 and 128 entries, each with a different name. An empty list is rejected; use "none" to allow no tool's results. (see [below for nested schema](#nestedatt--items--tools--agent_toolset_20260401--configs--web_fetch--url_sources--client_tool_results--only--tools))

<a id="nestedatt--items--tools--agent_toolset_20260401--configs--web_fetch--url_sources--client_tool_results--only--tools"></a>
### Nested Schema for `items.tools.agent_toolset_20260401.configs.web_fetch.url_sources.client_tool_results.only.tools`

Read-Only:

- `name` (String) Name of the tool. Compared exactly, so upper and lower case letters are different.




<a id="nestedatt--items--tools--agent_toolset_20260401--configs--web_fetch--url_sources--server_tool_results"></a>
### Nested Schema for `items.tools.agent_toolset_20260401.configs.web_fetch.url_sources.server_tool_results`

Read-Only:

- `all` (Attributes) (see [below for nested schema](#nestedatt--items--tools--agent_toolset_20260401--configs--web_fetch--url_sources--server_tool_results--all))
- `except` (Attributes) (see [below for nested schema](#nestedatt--items--tools--agent_toolset_20260401--configs--web_fetch--url_sources--server_tool_results--except))
- `none` (Attributes) (see [below for nested schema](#nestedatt--items--tools--agent_toolset_20260401--configs--web_fetch--url_sources--server_tool_results--none))
- `only` (Attributes) (see [below for nested schema](#nestedatt--items--tools--agent_toolset_20260401--configs--web_fetch--url_sources--server_tool_results--only))

<a id="nestedatt--items--tools--agent_toolset_20260401--configs--web_fetch--url_sources--server_tool_results--all"></a>
### Nested Schema for `items.tools.agent_toolset_20260401.configs.web_fetch.url_sources.server_tool_results.all`


<a id="nestedatt--items--tools--agent_toolset_20260401--configs--web_fetch--url_sources--server_tool_results--except"></a>
### Nested Schema for `items.tools.agent_toolset_20260401.configs.web_fetch.url_sources.server_tool_results.except`

Read-Only:

- `tools` (Attributes List) The tools whose results do not contribute. Between 1 and 128 entries, each with a different name. An empty list is rejected; use "all" to leave out no tool's results. (see [below for nested schema](#nestedatt--items--tools--agent_toolset_20260401--configs--web_fetch--url_sources--server_tool_results--except--tools))

<a id="nestedatt--items--tools--agent_toolset_20260401--configs--web_fetch--url_sources--server_tool_results--except--tools"></a>
### Nested Schema for `items.tools.agent_toolset_20260401.configs.web_fetch.url_sources.server_tool_results.except.tools`

Read-Only:

- `name` (String) Name of the tool. Compared exactly, so upper and lower case letters are different.



<a id="nestedatt--items--tools--agent_toolset_20260401--configs--web_fetch--url_sources--server_tool_results--none"></a>
### Nested Schema for `items.tools.agent_toolset_20260401.configs.web_fetch.url_sources.server_tool_results.none`


<a id="nestedatt--items--tools--agent_toolset_20260401--configs--web_fetch--url_sources--server_tool_results--only"></a>
### Nested Schema for `items.tools.agent_toolset_20260401.configs.web_fetch.url_sources.server_tool_results.only`

Read-Only:

- `tools` (Attributes List) The tools whose results contribute. Between 1 and 128 entries, each with a different name. An empty list is rejected; use "none" to allow no tool's results. (see [below for nested schema](#nestedatt--items--tools--agent_toolset_20260401--configs--web_fetch--url_sources--server_tool_results--only--tools))

<a id="nestedatt--items--tools--agent_toolset_20260401--configs--web_fetch--url_sources--server_tool_results--only--tools"></a>
### Nested Schema for `items.tools.agent_toolset_20260401.configs.web_fetch.url_sources.server_tool_results.only.tools`

Read-Only:

- `name` (String) Name of the tool. Compared exactly, so upper and lower case letters are different.




<a id="nestedatt--items--tools--agent_toolset_20260401--configs--web_fetch--url_sources--user_input"></a>
### Nested Schema for `items.tools.agent_toolset_20260401.configs.web_fetch.url_sources.user_input`

Read-Only:

- `all` (Attributes) (see [below for nested schema](#nestedatt--items--tools--agent_toolset_20260401--configs--web_fetch--url_sources--user_input--all))
- `none` (Attributes) (see [below for nested schema](#nestedatt--items--tools--agent_toolset_20260401--configs--web_fetch--url_sources--user_input--none))

<a id="nestedatt--items--tools--agent_toolset_20260401--configs--web_fetch--url_sources--user_input--all"></a>
### Nested Schema for `items.tools.agent_toolset_20260401.configs.web_fetch.url_sources.user_input.all`


<a id="nestedatt--items--tools--agent_toolset_20260401--configs--web_fetch--url_sources--user_input--none"></a>
### Nested Schema for `items.tools.agent_toolset_20260401.configs.web_fetch.url_sources.user_input.none`





<a id="nestedatt--items--tools--agent_toolset_20260401--configs--web_search"></a>
### Nested Schema for `items.tools.agent_toolset_20260401.configs.web_search`

Read-Only:

- `allowed_domains` (List of String)
- `blocked_domains` (List of String)
- `enabled` (Boolean)
- `permission_policy` (Attributes) Permission policy for tool execution. (see [below for nested schema](#nestedatt--items--tools--agent_toolset_20260401--configs--web_search--permission_policy))
- `user_location` (Attributes) Approximate user location for search result localization. (see [below for nested schema](#nestedatt--items--tools--agent_toolset_20260401--configs--web_search--user_location))

<a id="nestedatt--items--tools--agent_toolset_20260401--configs--web_search--permission_policy"></a>
### Nested Schema for `items.tools.agent_toolset_20260401.configs.web_search.permission_policy`

Read-Only:

- `always_allow` (Attributes) (see [below for nested schema](#nestedatt--items--tools--agent_toolset_20260401--configs--web_search--permission_policy--always_allow))
- `always_ask` (Attributes) (see [below for nested schema](#nestedatt--items--tools--agent_toolset_20260401--configs--web_search--permission_policy--always_ask))
- `auto` (Attributes) (see [below for nested schema](#nestedatt--items--tools--agent_toolset_20260401--configs--web_search--permission_policy--auto))

<a id="nestedatt--items--tools--agent_toolset_20260401--configs--web_search--permission_policy--always_allow"></a>
### Nested Schema for `items.tools.agent_toolset_20260401.configs.web_search.permission_policy.always_allow`


<a id="nestedatt--items--tools--agent_toolset_20260401--configs--web_search--permission_policy--always_ask"></a>
### Nested Schema for `items.tools.agent_toolset_20260401.configs.web_search.permission_policy.always_ask`


<a id="nestedatt--items--tools--agent_toolset_20260401--configs--web_search--permission_policy--auto"></a>
### Nested Schema for `items.tools.agent_toolset_20260401.configs.web_search.permission_policy.auto`



<a id="nestedatt--items--tools--agent_toolset_20260401--configs--web_search--user_location"></a>
### Nested Schema for `items.tools.agent_toolset_20260401.configs.web_search.user_location`

Read-Only:

- `city` (String) City name.
- `country` (String) Two-letter ISO 3166-1 country code, uppercase.
- `region` (String) Region or state name.
- `timezone` (String) IANA timezone identifier, e.g. "America/Los_Angeles".



<a id="nestedatt--items--tools--agent_toolset_20260401--configs--write"></a>
### Nested Schema for `items.tools.agent_toolset_20260401.configs.write`

Read-Only:

- `enabled` (Boolean)
- `permission_policy` (Attributes) Permission policy for tool execution. (see [below for nested schema](#nestedatt--items--tools--agent_toolset_20260401--configs--write--permission_policy))

<a id="nestedatt--items--tools--agent_toolset_20260401--configs--write--permission_policy"></a>
### Nested Schema for `items.tools.agent_toolset_20260401.configs.write.permission_policy`

Read-Only:

- `always_allow` (Attributes) (see [below for nested schema](#nestedatt--items--tools--agent_toolset_20260401--configs--write--permission_policy--always_allow))
- `always_ask` (Attributes) (see [below for nested schema](#nestedatt--items--tools--agent_toolset_20260401--configs--write--permission_policy--always_ask))
- `auto` (Attributes) (see [below for nested schema](#nestedatt--items--tools--agent_toolset_20260401--configs--write--permission_policy--auto))

<a id="nestedatt--items--tools--agent_toolset_20260401--configs--write--permission_policy--always_allow"></a>
### Nested Schema for `items.tools.agent_toolset_20260401.configs.write.permission_policy.always_allow`


<a id="nestedatt--items--tools--agent_toolset_20260401--configs--write--permission_policy--always_ask"></a>
### Nested Schema for `items.tools.agent_toolset_20260401.configs.write.permission_policy.always_ask`


<a id="nestedatt--items--tools--agent_toolset_20260401--configs--write--permission_policy--auto"></a>
### Nested Schema for `items.tools.agent_toolset_20260401.configs.write.permission_policy.auto`





<a id="nestedatt--items--tools--agent_toolset_20260401--default_config"></a>
### Nested Schema for `items.tools.agent_toolset_20260401.default_config`

Read-Only:

- `enabled` (Boolean)
- `permission_policy` (Attributes) Permission policy for tool execution. (see [below for nested schema](#nestedatt--items--tools--agent_toolset_20260401--default_config--permission_policy))

<a id="nestedatt--items--tools--agent_toolset_20260401--default_config--permission_policy"></a>
### Nested Schema for `items.tools.agent_toolset_20260401.default_config.permission_policy`

Read-Only:

- `always_allow` (Attributes) (see [below for nested schema](#nestedatt--items--tools--agent_toolset_20260401--default_config--permission_policy--always_allow))
- `always_ask` (Attributes) (see [below for nested schema](#nestedatt--items--tools--agent_toolset_20260401--default_config--permission_policy--always_ask))
- `auto` (Attributes) (see [below for nested schema](#nestedatt--items--tools--agent_toolset_20260401--default_config--permission_policy--auto))

<a id="nestedatt--items--tools--agent_toolset_20260401--default_config--permission_policy--always_allow"></a>
### Nested Schema for `items.tools.agent_toolset_20260401.default_config.permission_policy.always_allow`


<a id="nestedatt--items--tools--agent_toolset_20260401--default_config--permission_policy--always_ask"></a>
### Nested Schema for `items.tools.agent_toolset_20260401.default_config.permission_policy.always_ask`


<a id="nestedatt--items--tools--agent_toolset_20260401--default_config--permission_policy--auto"></a>
### Nested Schema for `items.tools.agent_toolset_20260401.default_config.permission_policy.auto`





<a id="nestedatt--items--tools--custom"></a>
### Nested Schema for `items.tools.custom`

Read-Only:

- `description` (String)
- `input_schema` (String) JSON Schema for custom tool input parameters.
- `name` (String)
- `permission_policy` (Attributes) Permission policy for this tool. Can be absent when none was set, which means always_allow. (see [below for nested schema](#nestedatt--items--tools--custom--permission_policy))

<a id="nestedatt--items--tools--custom--permission_policy"></a>
### Nested Schema for `items.tools.custom.permission_policy`

Read-Only:

- `always_allow` (Attributes) (see [below for nested schema](#nestedatt--items--tools--custom--permission_policy--always_allow))
- `always_ask` (Attributes) (see [below for nested schema](#nestedatt--items--tools--custom--permission_policy--always_ask))
- `auto` (Attributes) (see [below for nested schema](#nestedatt--items--tools--custom--permission_policy--auto))

<a id="nestedatt--items--tools--custom--permission_policy--always_allow"></a>
### Nested Schema for `items.tools.custom.permission_policy.always_allow`


<a id="nestedatt--items--tools--custom--permission_policy--always_ask"></a>
### Nested Schema for `items.tools.custom.permission_policy.always_ask`


<a id="nestedatt--items--tools--custom--permission_policy--auto"></a>
### Nested Schema for `items.tools.custom.permission_policy.auto`




<a id="nestedatt--items--tools--mcp_toolset"></a>
### Nested Schema for `items.tools.mcp_toolset`

Read-Only:

- `configs` (Attributes List) (see [below for nested schema](#nestedatt--items--tools--mcp_toolset--configs))
- `default_config` (Attributes) Resolved default configuration for all tools from an MCP server. (see [below for nested schema](#nestedatt--items--tools--mcp_toolset--default_config))
- `mcp_server_name` (String)

<a id="nestedatt--items--tools--mcp_toolset--configs"></a>
### Nested Schema for `items.tools.mcp_toolset.configs`

Read-Only:

- `enabled` (Boolean)
- `name` (String)
- `permission_policy` (Attributes) Permission policy for tool execution. (see [below for nested schema](#nestedatt--items--tools--mcp_toolset--configs--permission_policy))

<a id="nestedatt--items--tools--mcp_toolset--configs--permission_policy"></a>
### Nested Schema for `items.tools.mcp_toolset.configs.permission_policy`

Read-Only:

- `always_allow` (Attributes) (see [below for nested schema](#nestedatt--items--tools--mcp_toolset--configs--permission_policy--always_allow))
- `always_ask` (Attributes) (see [below for nested schema](#nestedatt--items--tools--mcp_toolset--configs--permission_policy--always_ask))
- `auto` (Attributes) (see [below for nested schema](#nestedatt--items--tools--mcp_toolset--configs--permission_policy--auto))

<a id="nestedatt--items--tools--mcp_toolset--configs--permission_policy--always_allow"></a>
### Nested Schema for `items.tools.mcp_toolset.configs.permission_policy.always_allow`


<a id="nestedatt--items--tools--mcp_toolset--configs--permission_policy--always_ask"></a>
### Nested Schema for `items.tools.mcp_toolset.configs.permission_policy.always_ask`


<a id="nestedatt--items--tools--mcp_toolset--configs--permission_policy--auto"></a>
### Nested Schema for `items.tools.mcp_toolset.configs.permission_policy.auto`




<a id="nestedatt--items--tools--mcp_toolset--default_config"></a>
### Nested Schema for `items.tools.mcp_toolset.default_config`

Read-Only:

- `enabled` (Boolean)
- `permission_policy` (Attributes) Permission policy for tool execution. (see [below for nested schema](#nestedatt--items--tools--mcp_toolset--default_config--permission_policy))

<a id="nestedatt--items--tools--mcp_toolset--default_config--permission_policy"></a>
### Nested Schema for `items.tools.mcp_toolset.default_config.permission_policy`

Read-Only:

- `always_allow` (Attributes) (see [below for nested schema](#nestedatt--items--tools--mcp_toolset--default_config--permission_policy--always_allow))
- `always_ask` (Attributes) (see [below for nested schema](#nestedatt--items--tools--mcp_toolset--default_config--permission_policy--always_ask))
- `auto` (Attributes) (see [below for nested schema](#nestedatt--items--tools--mcp_toolset--default_config--permission_policy--auto))

<a id="nestedatt--items--tools--mcp_toolset--default_config--permission_policy--always_allow"></a>
### Nested Schema for `items.tools.mcp_toolset.default_config.permission_policy.always_allow`


<a id="nestedatt--items--tools--mcp_toolset--default_config--permission_policy--always_ask"></a>
### Nested Schema for `items.tools.mcp_toolset.default_config.permission_policy.always_ask`


<a id="nestedatt--items--tools--mcp_toolset--default_config--permission_policy--auto"></a>
### Nested Schema for `items.tools.mcp_toolset.default_config.permission_policy.auto`
