---
# generated by https://github.com/hashicorp/terraform-plugin-docs
page_title: "anthropic_beta_bedrock_agent Data Source - Anthropic"
subcategory: ""
description: |-
  A Managed Agents agent on Amazon Bedrock.
---

# anthropic_beta_bedrock_agent (Data Source)

A Managed Agents `agent` on Amazon Bedrock.



<!-- schema generated by tfplugindocs -->
## Schema

### Required

- `agent_id` (String) Unique identifier of the agent to retrieve.

### Optional

- `betas` (List of String) Values to send in the `anthropic-beta` header, in addition to `managed-agents-2026-04-01` (always sent) and the provider's `betas`.
- `version` (Number) Agent version. Omit for the most recent version. Must be at least 1 if specified.

### Read-Only

- `archived_at` (String) When the agent was archived. Null if not archived.
- `created_at` (String) When version 1 was created. The same on every version.
- `created_by` (Attributes) The caller that created the agent. The same on every version. Null when no creator was recorded. (see [below for nested schema](#nestedatt--created_by))
- `description` (String) Description of what the agent does. Null until set.
- `execution_identity` (Attributes) The IAM role that a session of this agent can take when its create-session request names no role (see the text of `execution_identity` on create session), as an object: `{"type": "aws_role", "role_arn": "<role ARN>"}`. This field does not limit the roles of the agent's sessions: a create-session request can name another role. It is not the execution role of the session's sandbox. This field is null only for an agent that was stored with no role, which no request can create. (see [below for nested schema](#nestedatt--execution_identity))
- `id` (String) Unique identifier of the agent to retrieve.
- `mcp_servers` (Attributes List) MCP servers the agent connects to. (see [below for nested schema](#nestedatt--mcp_servers))
- `metadata` (Map of String) Arbitrary key-value metadata.
- `model` (Attributes) Model the agent uses. (see [below for nested schema](#nestedatt--model))
- `multiagent` (Attributes) Multiagent orchestration configuration. Null when the agent is single-threaded. (see [below for nested schema](#nestedatt--multiagent))
- `name` (String) Human-readable name of the agent.
- `resource_arn` (String) ARN of the agent itself, not of an IAM role. It never changes. Null for an agent that was created without one.
- `skills` (Attributes List) Folders of skills available to the agent. (see [below for nested schema](#nestedatt--skills))
- `system` (String) System prompt. Null until set.
- `tools` (Attributes List) Tool configurations available to the agent, with every default filled in. (see [below for nested schema](#nestedatt--tools))
- `updated_at` (String) When this version was written.

<a id="nestedatt--created_by"></a>
### Nested Schema for `created_by`

Read-Only:

- `iam_user_actor` (Attributes) (see [below for nested schema](#nestedatt--created_by--iam_user_actor))
- `person_actor` (Attributes) (see [below for nested schema](#nestedatt--created_by--person_actor))
- `role_actor` (Attributes) (see [below for nested schema](#nestedatt--created_by--role_actor))
- `root_user_actor` (Attributes) (see [below for nested schema](#nestedatt--created_by--root_user_actor))

<a id="nestedatt--created_by--iam_user_actor"></a>
### Nested Schema for `created_by.iam_user_actor`

Read-Only:

- `arn` (String) The IAM user's ARN at the time of the request. Renaming the user changes its ARN and not its ID.
- `iam_user_id` (String) The IAM user's unique ID.


<a id="nestedatt--created_by--person_actor"></a>
### Nested Schema for `created_by.person_actor`

Read-Only:

- `issuer` (String) The person's identity provider.
- `subject` (String) The person's subject at that identity provider.


<a id="nestedatt--created_by--role_actor"></a>
### Nested Schema for `created_by.role_actor`

Read-Only:

- `arn` (String) The IAM role's ARN.
- `role_id` (String) The IAM role's unique ID.


<a id="nestedatt--created_by--root_user_actor"></a>
### Nested Schema for `created_by.root_user_actor`

Read-Only:

- `arn` (String) The root user's ARN.



<a id="nestedatt--execution_identity"></a>
### Nested Schema for `execution_identity`

Read-Only:

- `aws_role` (Attributes) (see [below for nested schema](#nestedatt--execution_identity--aws_role))

<a id="nestedatt--execution_identity--aws_role"></a>
### Nested Schema for `execution_identity.aws_role`

Read-Only:

- `role_arn` (String) The IAM role's ARN.



<a id="nestedatt--mcp_servers"></a>
### Nested Schema for `mcp_servers`

Read-Only:

- `aws_agentcore_gateway` (Attributes) (see [below for nested schema](#nestedatt--mcp_servers--aws_agentcore_gateway))

<a id="nestedatt--mcp_servers--aws_agentcore_gateway"></a>
### Nested Schema for `mcp_servers.aws_agentcore_gateway`

Read-Only:

- `gateway_arn` (String) ARN of the gateway.
- `name` (String) Unique name of this server, referenced by mcp_toolset configurations.



<a id="nestedatt--model"></a>
### Nested Schema for `model`

Read-Only:

- `effort` (Attributes) How hard Claude works on each inference call. One of `low`, `medium`, `high`, `xhigh`, `max`. Always present; resolved to the per-model default at save time when not supplied. (see [below for nested schema](#nestedatt--model--effort))
- `id` (String) The model that will power your agent.

See [models](https://docs.anthropic.com/en/docs/models-overview) for additional details and options.
- `inference_geo` (String) Geographic region for model inference. When unset, requests fall through to the workspace's default_inference_geo.
- `speed` (String) Inference speed mode. `fast` provides significantly faster output token generation at premium pricing. Defaults to `standard`. Not all models support `fast`; invalid combinations are rejected at create time.
Available values: "standard", "fast".

<a id="nestedatt--model--effort"></a>
### Nested Schema for `model.effort`

Read-Only:

- `high` (Attributes) (see [below for nested schema](#nestedatt--model--effort--high))
- `low` (Attributes) (see [below for nested schema](#nestedatt--model--effort--low))
- `max` (Attributes) (see [below for nested schema](#nestedatt--model--effort--max))
- `medium` (Attributes) (see [below for nested schema](#nestedatt--model--effort--medium))
- `xhigh` (Attributes) (see [below for nested schema](#nestedatt--model--effort--xhigh))

<a id="nestedatt--model--effort--high"></a>
### Nested Schema for `model.effort.high`


<a id="nestedatt--model--effort--low"></a>
### Nested Schema for `model.effort.low`


<a id="nestedatt--model--effort--max"></a>
### Nested Schema for `model.effort.max`


<a id="nestedatt--model--effort--medium"></a>
### Nested Schema for `model.effort.medium`


<a id="nestedatt--model--effort--xhigh"></a>
### Nested Schema for `model.effort.xhigh`




<a id="nestedatt--multiagent"></a>
### Nested Schema for `multiagent`

Read-Only:

- `coordinator` (Attributes) (see [below for nested schema](#nestedatt--multiagent--coordinator))

<a id="nestedatt--multiagent--coordinator"></a>
### Nested Schema for `multiagent.coordinator`

Read-Only:

- `agents` (Attributes List) Agents the coordinator may spawn as session threads, each resolved to a specific version. (see [below for nested schema](#nestedatt--multiagent--coordinator--agents))

<a id="nestedatt--multiagent--coordinator--agents"></a>
### Nested Schema for `multiagent.coordinator.agents`

Read-Only:

- `agent` (Attributes) (see [below for nested schema](#nestedatt--multiagent--coordinator--agents--agent))

<a id="nestedatt--multiagent--coordinator--agents--agent"></a>
### Nested Schema for `multiagent.coordinator.agents.agent`

Read-Only:

- `id` (String)
- `version` (Number)





<a id="nestedatt--skills"></a>
### Nested Schema for `skills`

Read-Only:

- `s3_mount` (Attributes) (see [below for nested schema](#nestedatt--skills--s3_mount))
- `sandbox_path` (Attributes) (see [below for nested schema](#nestedatt--skills--sandbox_path))

<a id="nestedatt--skills--s3_mount"></a>
### Nested Schema for `skills.s3_mount`

Read-Only:

- `mount_path` (String) Where the folder is mounted in the sandbox.
- `region` (String) AWS Region of the bucket.
- `s3_uri` (String) The S3 folder, with exactly one trailing `/`. `{session_id}` is returned as written.


<a id="nestedatt--skills--sandbox_path"></a>
### Nested Schema for `skills.sandbox_path`

Read-Only:

- `path` (String) Absolute path of the folder.



<a id="nestedatt--tools"></a>
### Nested Schema for `tools`

Read-Only:

- `agent_toolset_20260401` (Attributes) (see [below for nested schema](#nestedatt--tools--agent_toolset_20260401))
- `custom` (Attributes) (see [below for nested schema](#nestedatt--tools--custom))
- `mcp_toolset` (Attributes) (see [below for nested schema](#nestedatt--tools--mcp_toolset))
- `memory_toolset_20261030` (Attributes) (see [below for nested schema](#nestedatt--tools--memory_toolset_20261030))

<a id="nestedatt--tools--agent_toolset_20260401"></a>
### Nested Schema for `tools.agent_toolset_20260401`

Read-Only:

- `configs` (Attributes List) (see [below for nested schema](#nestedatt--tools--agent_toolset_20260401--configs))
- `default_config` (Attributes) Resolved default configuration for agent tools. (see [below for nested schema](#nestedatt--tools--agent_toolset_20260401--default_config))

<a id="nestedatt--tools--agent_toolset_20260401--configs"></a>
### Nested Schema for `tools.agent_toolset_20260401.configs`

Read-Only:

- `bash` (Attributes) (see [below for nested schema](#nestedatt--tools--agent_toolset_20260401--configs--bash))
- `edit` (Attributes) (see [below for nested schema](#nestedatt--tools--agent_toolset_20260401--configs--edit))
- `glob` (Attributes) (see [below for nested schema](#nestedatt--tools--agent_toolset_20260401--configs--glob))
- `grep` (Attributes) (see [below for nested schema](#nestedatt--tools--agent_toolset_20260401--configs--grep))
- `read` (Attributes) (see [below for nested schema](#nestedatt--tools--agent_toolset_20260401--configs--read))
- `web_fetch` (Attributes) (see [below for nested schema](#nestedatt--tools--agent_toolset_20260401--configs--web_fetch))
- `web_search` (Attributes) (see [below for nested schema](#nestedatt--tools--agent_toolset_20260401--configs--web_search))
- `write` (Attributes) (see [below for nested schema](#nestedatt--tools--agent_toolset_20260401--configs--write))

<a id="nestedatt--tools--agent_toolset_20260401--configs--bash"></a>
### Nested Schema for `tools.agent_toolset_20260401.configs.bash`

Read-Only:

- `enabled` (Boolean)
- `permission_policy` (Attributes) Permission policy for tool execution. (see [below for nested schema](#nestedatt--tools--agent_toolset_20260401--configs--bash--permission_policy))

<a id="nestedatt--tools--agent_toolset_20260401--configs--bash--permission_policy"></a>
### Nested Schema for `tools.agent_toolset_20260401.configs.bash.permission_policy`

Read-Only:

- `always_allow` (Attributes) (see [below for nested schema](#nestedatt--tools--agent_toolset_20260401--configs--bash--permission_policy--always_allow))
- `always_ask` (Attributes) (see [below for nested schema](#nestedatt--tools--agent_toolset_20260401--configs--bash--permission_policy--always_ask))
- `auto` (Attributes) (see [below for nested schema](#nestedatt--tools--agent_toolset_20260401--configs--bash--permission_policy--auto))

<a id="nestedatt--tools--agent_toolset_20260401--configs--bash--permission_policy--always_allow"></a>
### Nested Schema for `tools.agent_toolset_20260401.configs.bash.permission_policy.always_allow`


<a id="nestedatt--tools--agent_toolset_20260401--configs--bash--permission_policy--always_ask"></a>
### Nested Schema for `tools.agent_toolset_20260401.configs.bash.permission_policy.always_ask`


<a id="nestedatt--tools--agent_toolset_20260401--configs--bash--permission_policy--auto"></a>
### Nested Schema for `tools.agent_toolset_20260401.configs.bash.permission_policy.auto`




<a id="nestedatt--tools--agent_toolset_20260401--configs--edit"></a>
### Nested Schema for `tools.agent_toolset_20260401.configs.edit`

Read-Only:

- `enabled` (Boolean)
- `permission_policy` (Attributes) Permission policy for tool execution. (see [below for nested schema](#nestedatt--tools--agent_toolset_20260401--configs--edit--permission_policy))

<a id="nestedatt--tools--agent_toolset_20260401--configs--edit--permission_policy"></a>
### Nested Schema for `tools.agent_toolset_20260401.configs.edit.permission_policy`

Read-Only:

- `always_allow` (Attributes) (see [below for nested schema](#nestedatt--tools--agent_toolset_20260401--configs--edit--permission_policy--always_allow))
- `always_ask` (Attributes) (see [below for nested schema](#nestedatt--tools--agent_toolset_20260401--configs--edit--permission_policy--always_ask))
- `auto` (Attributes) (see [below for nested schema](#nestedatt--tools--agent_toolset_20260401--configs--edit--permission_policy--auto))

<a id="nestedatt--tools--agent_toolset_20260401--configs--edit--permission_policy--always_allow"></a>
### Nested Schema for `tools.agent_toolset_20260401.configs.edit.permission_policy.always_allow`


<a id="nestedatt--tools--agent_toolset_20260401--configs--edit--permission_policy--always_ask"></a>
### Nested Schema for `tools.agent_toolset_20260401.configs.edit.permission_policy.always_ask`


<a id="nestedatt--tools--agent_toolset_20260401--configs--edit--permission_policy--auto"></a>
### Nested Schema for `tools.agent_toolset_20260401.configs.edit.permission_policy.auto`




<a id="nestedatt--tools--agent_toolset_20260401--configs--glob"></a>
### Nested Schema for `tools.agent_toolset_20260401.configs.glob`

Read-Only:

- `enabled` (Boolean)
- `permission_policy` (Attributes) Permission policy for tool execution. (see [below for nested schema](#nestedatt--tools--agent_toolset_20260401--configs--glob--permission_policy))

<a id="nestedatt--tools--agent_toolset_20260401--configs--glob--permission_policy"></a>
### Nested Schema for `tools.agent_toolset_20260401.configs.glob.permission_policy`

Read-Only:

- `always_allow` (Attributes) (see [below for nested schema](#nestedatt--tools--agent_toolset_20260401--configs--glob--permission_policy--always_allow))
- `always_ask` (Attributes) (see [below for nested schema](#nestedatt--tools--agent_toolset_20260401--configs--glob--permission_policy--always_ask))
- `auto` (Attributes) (see [below for nested schema](#nestedatt--tools--agent_toolset_20260401--configs--glob--permission_policy--auto))

<a id="nestedatt--tools--agent_toolset_20260401--configs--glob--permission_policy--always_allow"></a>
### Nested Schema for `tools.agent_toolset_20260401.configs.glob.permission_policy.always_allow`


<a id="nestedatt--tools--agent_toolset_20260401--configs--glob--permission_policy--always_ask"></a>
### Nested Schema for `tools.agent_toolset_20260401.configs.glob.permission_policy.always_ask`


<a id="nestedatt--tools--agent_toolset_20260401--configs--glob--permission_policy--auto"></a>
### Nested Schema for `tools.agent_toolset_20260401.configs.glob.permission_policy.auto`




<a id="nestedatt--tools--agent_toolset_20260401--configs--grep"></a>
### Nested Schema for `tools.agent_toolset_20260401.configs.grep`

Read-Only:

- `enabled` (Boolean)
- `permission_policy` (Attributes) Permission policy for tool execution. (see [below for nested schema](#nestedatt--tools--agent_toolset_20260401--configs--grep--permission_policy))

<a id="nestedatt--tools--agent_toolset_20260401--configs--grep--permission_policy"></a>
### Nested Schema for `tools.agent_toolset_20260401.configs.grep.permission_policy`

Read-Only:

- `always_allow` (Attributes) (see [below for nested schema](#nestedatt--tools--agent_toolset_20260401--configs--grep--permission_policy--always_allow))
- `always_ask` (Attributes) (see [below for nested schema](#nestedatt--tools--agent_toolset_20260401--configs--grep--permission_policy--always_ask))
- `auto` (Attributes) (see [below for nested schema](#nestedatt--tools--agent_toolset_20260401--configs--grep--permission_policy--auto))

<a id="nestedatt--tools--agent_toolset_20260401--configs--grep--permission_policy--always_allow"></a>
### Nested Schema for `tools.agent_toolset_20260401.configs.grep.permission_policy.always_allow`


<a id="nestedatt--tools--agent_toolset_20260401--configs--grep--permission_policy--always_ask"></a>
### Nested Schema for `tools.agent_toolset_20260401.configs.grep.permission_policy.always_ask`


<a id="nestedatt--tools--agent_toolset_20260401--configs--grep--permission_policy--auto"></a>
### Nested Schema for `tools.agent_toolset_20260401.configs.grep.permission_policy.auto`




<a id="nestedatt--tools--agent_toolset_20260401--configs--read"></a>
### Nested Schema for `tools.agent_toolset_20260401.configs.read`

Read-Only:

- `enabled` (Boolean)
- `permission_policy` (Attributes) Permission policy for tool execution. (see [below for nested schema](#nestedatt--tools--agent_toolset_20260401--configs--read--permission_policy))

<a id="nestedatt--tools--agent_toolset_20260401--configs--read--permission_policy"></a>
### Nested Schema for `tools.agent_toolset_20260401.configs.read.permission_policy`

Read-Only:

- `always_allow` (Attributes) (see [below for nested schema](#nestedatt--tools--agent_toolset_20260401--configs--read--permission_policy--always_allow))
- `always_ask` (Attributes) (see [below for nested schema](#nestedatt--tools--agent_toolset_20260401--configs--read--permission_policy--always_ask))
- `auto` (Attributes) (see [below for nested schema](#nestedatt--tools--agent_toolset_20260401--configs--read--permission_policy--auto))

<a id="nestedatt--tools--agent_toolset_20260401--configs--read--permission_policy--always_allow"></a>
### Nested Schema for `tools.agent_toolset_20260401.configs.read.permission_policy.always_allow`


<a id="nestedatt--tools--agent_toolset_20260401--configs--read--permission_policy--always_ask"></a>
### Nested Schema for `tools.agent_toolset_20260401.configs.read.permission_policy.always_ask`


<a id="nestedatt--tools--agent_toolset_20260401--configs--read--permission_policy--auto"></a>
### Nested Schema for `tools.agent_toolset_20260401.configs.read.permission_policy.auto`




<a id="nestedatt--tools--agent_toolset_20260401--configs--web_fetch"></a>
### Nested Schema for `tools.agent_toolset_20260401.configs.web_fetch`

Read-Only:

- `allowed_domains` (List of String)
- `blocked_domains` (List of String)
- `enabled` (Boolean)
- `max_content_tokens` (Number)
- `permission_policy` (Attributes) Permission policy for tool execution. (see [below for nested schema](#nestedatt--tools--agent_toolset_20260401--configs--web_fetch--permission_policy))
- `url_sources` (Attributes) Which sources contribute URLs the tool may fetch, always in the object form. Null when not set, which allows every source. (see [below for nested schema](#nestedatt--tools--agent_toolset_20260401--configs--web_fetch--url_sources))

<a id="nestedatt--tools--agent_toolset_20260401--configs--web_fetch--permission_policy"></a>
### Nested Schema for `tools.agent_toolset_20260401.configs.web_fetch.permission_policy`

Read-Only:

- `always_allow` (Attributes) (see [below for nested schema](#nestedatt--tools--agent_toolset_20260401--configs--web_fetch--permission_policy--always_allow))
- `always_ask` (Attributes) (see [below for nested schema](#nestedatt--tools--agent_toolset_20260401--configs--web_fetch--permission_policy--always_ask))
- `auto` (Attributes) (see [below for nested schema](#nestedatt--tools--agent_toolset_20260401--configs--web_fetch--permission_policy--auto))

<a id="nestedatt--tools--agent_toolset_20260401--configs--web_fetch--permission_policy--always_allow"></a>
### Nested Schema for `tools.agent_toolset_20260401.configs.web_fetch.permission_policy.always_allow`


<a id="nestedatt--tools--agent_toolset_20260401--configs--web_fetch--permission_policy--always_ask"></a>
### Nested Schema for `tools.agent_toolset_20260401.configs.web_fetch.permission_policy.always_ask`


<a id="nestedatt--tools--agent_toolset_20260401--configs--web_fetch--permission_policy--auto"></a>
### Nested Schema for `tools.agent_toolset_20260401.configs.web_fetch.permission_policy.auto`



<a id="nestedatt--tools--agent_toolset_20260401--configs--web_fetch--url_sources"></a>
### Nested Schema for `tools.agent_toolset_20260401.configs.web_fetch.url_sources`

Read-Only:

- `client_tool_results` (Attributes) Which custom tools' results contribute URLs that may be fetched. Null when not set, which allows every custom tool's results. (see [below for nested schema](#nestedatt--tools--agent_toolset_20260401--configs--web_fetch--url_sources--client_tool_results))
- `server_tool_results` (Attributes) Which of the web_search and web_fetch tools' results contribute URLs that may be fetched. Null when not set, which allows both. (see [below for nested schema](#nestedatt--tools--agent_toolset_20260401--configs--web_fetch--url_sources--server_tool_results))
- `user_input` (Attributes) Whether URLs in the text of user messages may be fetched. Null when not set, which allows them. (see [below for nested schema](#nestedatt--tools--agent_toolset_20260401--configs--web_fetch--url_sources--user_input))

<a id="nestedatt--tools--agent_toolset_20260401--configs--web_fetch--url_sources--client_tool_results"></a>
### Nested Schema for `tools.agent_toolset_20260401.configs.web_fetch.url_sources.client_tool_results`

Read-Only:

- `all` (Attributes) (see [below for nested schema](#nestedatt--tools--agent_toolset_20260401--configs--web_fetch--url_sources--client_tool_results--all))
- `except` (Attributes) (see [below for nested schema](#nestedatt--tools--agent_toolset_20260401--configs--web_fetch--url_sources--client_tool_results--except))
- `none` (Attributes) (see [below for nested schema](#nestedatt--tools--agent_toolset_20260401--configs--web_fetch--url_sources--client_tool_results--none))
- `only` (Attributes) (see [below for nested schema](#nestedatt--tools--agent_toolset_20260401--configs--web_fetch--url_sources--client_tool_results--only))

<a id="nestedatt--tools--agent_toolset_20260401--configs--web_fetch--url_sources--client_tool_results--all"></a>
### Nested Schema for `tools.agent_toolset_20260401.configs.web_fetch.url_sources.client_tool_results.all`


<a id="nestedatt--tools--agent_toolset_20260401--configs--web_fetch--url_sources--client_tool_results--except"></a>
### Nested Schema for `tools.agent_toolset_20260401.configs.web_fetch.url_sources.client_tool_results.except`

Read-Only:

- `tools` (Attributes List) The tools whose results do not contribute. Between 1 and 128 entries, each with a different name. An empty list is rejected; use "all" to leave out no tool's results. (see [below for nested schema](#nestedatt--tools--agent_toolset_20260401--configs--web_fetch--url_sources--client_tool_results--except--tools))

<a id="nestedatt--tools--agent_toolset_20260401--configs--web_fetch--url_sources--client_tool_results--except--tools"></a>
### Nested Schema for `tools.agent_toolset_20260401.configs.web_fetch.url_sources.client_tool_results.except.tools`

Read-Only:

- `name` (String) Name of the tool. Compared exactly, so upper and lower case letters are different.



<a id="nestedatt--tools--agent_toolset_20260401--configs--web_fetch--url_sources--client_tool_results--none"></a>
### Nested Schema for `tools.agent_toolset_20260401.configs.web_fetch.url_sources.client_tool_results.none`


<a id="nestedatt--tools--agent_toolset_20260401--configs--web_fetch--url_sources--client_tool_results--only"></a>
### Nested Schema for `tools.agent_toolset_20260401.configs.web_fetch.url_sources.client_tool_results.only`

Read-Only:

- `tools` (Attributes List) The tools whose results contribute. Between 1 and 128 entries, each with a different name. An empty list is rejected; use "none" to allow no tool's results. (see [below for nested schema](#nestedatt--tools--agent_toolset_20260401--configs--web_fetch--url_sources--client_tool_results--only--tools))

<a id="nestedatt--tools--agent_toolset_20260401--configs--web_fetch--url_sources--client_tool_results--only--tools"></a>
### Nested Schema for `tools.agent_toolset_20260401.configs.web_fetch.url_sources.client_tool_results.only.tools`

Read-Only:

- `name` (String) Name of the tool. Compared exactly, so upper and lower case letters are different.




<a id="nestedatt--tools--agent_toolset_20260401--configs--web_fetch--url_sources--server_tool_results"></a>
### Nested Schema for `tools.agent_toolset_20260401.configs.web_fetch.url_sources.server_tool_results`

Read-Only:

- `all` (Attributes) (see [below for nested schema](#nestedatt--tools--agent_toolset_20260401--configs--web_fetch--url_sources--server_tool_results--all))
- `except` (Attributes) (see [below for nested schema](#nestedatt--tools--agent_toolset_20260401--configs--web_fetch--url_sources--server_tool_results--except))
- `none` (Attributes) (see [below for nested schema](#nestedatt--tools--agent_toolset_20260401--configs--web_fetch--url_sources--server_tool_results--none))
- `only` (Attributes) (see [below for nested schema](#nestedatt--tools--agent_toolset_20260401--configs--web_fetch--url_sources--server_tool_results--only))

<a id="nestedatt--tools--agent_toolset_20260401--configs--web_fetch--url_sources--server_tool_results--all"></a>
### Nested Schema for `tools.agent_toolset_20260401.configs.web_fetch.url_sources.server_tool_results.all`


<a id="nestedatt--tools--agent_toolset_20260401--configs--web_fetch--url_sources--server_tool_results--except"></a>
### Nested Schema for `tools.agent_toolset_20260401.configs.web_fetch.url_sources.server_tool_results.except`

Read-Only:

- `tools` (Attributes List) The tools whose results do not contribute. Between 1 and 128 entries, each with a different name. An empty list is rejected; use "all" to leave out no tool's results. (see [below for nested schema](#nestedatt--tools--agent_toolset_20260401--configs--web_fetch--url_sources--server_tool_results--except--tools))

<a id="nestedatt--tools--agent_toolset_20260401--configs--web_fetch--url_sources--server_tool_results--except--tools"></a>
### Nested Schema for `tools.agent_toolset_20260401.configs.web_fetch.url_sources.server_tool_results.except.tools`

Read-Only:

- `name` (String) Name of the tool. Compared exactly, so upper and lower case letters are different.



<a id="nestedatt--tools--agent_toolset_20260401--configs--web_fetch--url_sources--server_tool_results--none"></a>
### Nested Schema for `tools.agent_toolset_20260401.configs.web_fetch.url_sources.server_tool_results.none`


<a id="nestedatt--tools--agent_toolset_20260401--configs--web_fetch--url_sources--server_tool_results--only"></a>
### Nested Schema for `tools.agent_toolset_20260401.configs.web_fetch.url_sources.server_tool_results.only`

Read-Only:

- `tools` (Attributes List) The tools whose results contribute. Between 1 and 128 entries, each with a different name. An empty list is rejected; use "none" to allow no tool's results. (see [below for nested schema](#nestedatt--tools--agent_toolset_20260401--configs--web_fetch--url_sources--server_tool_results--only--tools))

<a id="nestedatt--tools--agent_toolset_20260401--configs--web_fetch--url_sources--server_tool_results--only--tools"></a>
### Nested Schema for `tools.agent_toolset_20260401.configs.web_fetch.url_sources.server_tool_results.only.tools`

Read-Only:

- `name` (String) Name of the tool. Compared exactly, so upper and lower case letters are different.




<a id="nestedatt--tools--agent_toolset_20260401--configs--web_fetch--url_sources--user_input"></a>
### Nested Schema for `tools.agent_toolset_20260401.configs.web_fetch.url_sources.user_input`

Read-Only:

- `all` (Attributes) (see [below for nested schema](#nestedatt--tools--agent_toolset_20260401--configs--web_fetch--url_sources--user_input--all))
- `none` (Attributes) (see [below for nested schema](#nestedatt--tools--agent_toolset_20260401--configs--web_fetch--url_sources--user_input--none))

<a id="nestedatt--tools--agent_toolset_20260401--configs--web_fetch--url_sources--user_input--all"></a>
### Nested Schema for `tools.agent_toolset_20260401.configs.web_fetch.url_sources.user_input.all`


<a id="nestedatt--tools--agent_toolset_20260401--configs--web_fetch--url_sources--user_input--none"></a>
### Nested Schema for `tools.agent_toolset_20260401.configs.web_fetch.url_sources.user_input.none`





<a id="nestedatt--tools--agent_toolset_20260401--configs--web_search"></a>
### Nested Schema for `tools.agent_toolset_20260401.configs.web_search`

Read-Only:

- `allowed_domains` (List of String)
- `blocked_domains` (List of String)
- `enabled` (Boolean)
- `permission_policy` (Attributes) Permission policy for tool execution. (see [below for nested schema](#nestedatt--tools--agent_toolset_20260401--configs--web_search--permission_policy))
- `user_location` (Attributes) Approximate user location for search result localization. (see [below for nested schema](#nestedatt--tools--agent_toolset_20260401--configs--web_search--user_location))

<a id="nestedatt--tools--agent_toolset_20260401--configs--web_search--permission_policy"></a>
### Nested Schema for `tools.agent_toolset_20260401.configs.web_search.permission_policy`

Read-Only:

- `always_allow` (Attributes) (see [below for nested schema](#nestedatt--tools--agent_toolset_20260401--configs--web_search--permission_policy--always_allow))
- `always_ask` (Attributes) (see [below for nested schema](#nestedatt--tools--agent_toolset_20260401--configs--web_search--permission_policy--always_ask))
- `auto` (Attributes) (see [below for nested schema](#nestedatt--tools--agent_toolset_20260401--configs--web_search--permission_policy--auto))

<a id="nestedatt--tools--agent_toolset_20260401--configs--web_search--permission_policy--always_allow"></a>
### Nested Schema for `tools.agent_toolset_20260401.configs.web_search.permission_policy.always_allow`


<a id="nestedatt--tools--agent_toolset_20260401--configs--web_search--permission_policy--always_ask"></a>
### Nested Schema for `tools.agent_toolset_20260401.configs.web_search.permission_policy.always_ask`


<a id="nestedatt--tools--agent_toolset_20260401--configs--web_search--permission_policy--auto"></a>
### Nested Schema for `tools.agent_toolset_20260401.configs.web_search.permission_policy.auto`



<a id="nestedatt--tools--agent_toolset_20260401--configs--web_search--user_location"></a>
### Nested Schema for `tools.agent_toolset_20260401.configs.web_search.user_location`

Read-Only:

- `city` (String) City name.
- `country` (String) Two-letter ISO 3166-1 country code, uppercase.
- `region` (String) Region or state name.
- `timezone` (String) IANA timezone identifier, e.g. "America/Los_Angeles".



<a id="nestedatt--tools--agent_toolset_20260401--configs--write"></a>
### Nested Schema for `tools.agent_toolset_20260401.configs.write`

Read-Only:

- `enabled` (Boolean)
- `permission_policy` (Attributes) Permission policy for tool execution. (see [below for nested schema](#nestedatt--tools--agent_toolset_20260401--configs--write--permission_policy))

<a id="nestedatt--tools--agent_toolset_20260401--configs--write--permission_policy"></a>
### Nested Schema for `tools.agent_toolset_20260401.configs.write.permission_policy`

Read-Only:

- `always_allow` (Attributes) (see [below for nested schema](#nestedatt--tools--agent_toolset_20260401--configs--write--permission_policy--always_allow))
- `always_ask` (Attributes) (see [below for nested schema](#nestedatt--tools--agent_toolset_20260401--configs--write--permission_policy--always_ask))
- `auto` (Attributes) (see [below for nested schema](#nestedatt--tools--agent_toolset_20260401--configs--write--permission_policy--auto))

<a id="nestedatt--tools--agent_toolset_20260401--configs--write--permission_policy--always_allow"></a>
### Nested Schema for `tools.agent_toolset_20260401.configs.write.permission_policy.always_allow`


<a id="nestedatt--tools--agent_toolset_20260401--configs--write--permission_policy--always_ask"></a>
### Nested Schema for `tools.agent_toolset_20260401.configs.write.permission_policy.always_ask`


<a id="nestedatt--tools--agent_toolset_20260401--configs--write--permission_policy--auto"></a>
### Nested Schema for `tools.agent_toolset_20260401.configs.write.permission_policy.auto`





<a id="nestedatt--tools--agent_toolset_20260401--default_config"></a>
### Nested Schema for `tools.agent_toolset_20260401.default_config`

Read-Only:

- `enabled` (Boolean)
- `permission_policy` (Attributes) Permission policy for tool execution. (see [below for nested schema](#nestedatt--tools--agent_toolset_20260401--default_config--permission_policy))

<a id="nestedatt--tools--agent_toolset_20260401--default_config--permission_policy"></a>
### Nested Schema for `tools.agent_toolset_20260401.default_config.permission_policy`

Read-Only:

- `always_allow` (Attributes) (see [below for nested schema](#nestedatt--tools--agent_toolset_20260401--default_config--permission_policy--always_allow))
- `always_ask` (Attributes) (see [below for nested schema](#nestedatt--tools--agent_toolset_20260401--default_config--permission_policy--always_ask))
- `auto` (Attributes) (see [below for nested schema](#nestedatt--tools--agent_toolset_20260401--default_config--permission_policy--auto))

<a id="nestedatt--tools--agent_toolset_20260401--default_config--permission_policy--always_allow"></a>
### Nested Schema for `tools.agent_toolset_20260401.default_config.permission_policy.always_allow`


<a id="nestedatt--tools--agent_toolset_20260401--default_config--permission_policy--always_ask"></a>
### Nested Schema for `tools.agent_toolset_20260401.default_config.permission_policy.always_ask`


<a id="nestedatt--tools--agent_toolset_20260401--default_config--permission_policy--auto"></a>
### Nested Schema for `tools.agent_toolset_20260401.default_config.permission_policy.auto`





<a id="nestedatt--tools--custom"></a>
### Nested Schema for `tools.custom`

Read-Only:

- `description` (String)
- `input_schema` (String) JSON Schema for custom tool input parameters.
- `name` (String)
- `permission_policy` (Attributes) Permission policy for this tool. Can be absent when none was set, which means always_allow. (see [below for nested schema](#nestedatt--tools--custom--permission_policy))

<a id="nestedatt--tools--custom--permission_policy"></a>
### Nested Schema for `tools.custom.permission_policy`

Read-Only:

- `always_allow` (Attributes) (see [below for nested schema](#nestedatt--tools--custom--permission_policy--always_allow))
- `always_ask` (Attributes) (see [below for nested schema](#nestedatt--tools--custom--permission_policy--always_ask))
- `auto` (Attributes) (see [below for nested schema](#nestedatt--tools--custom--permission_policy--auto))

<a id="nestedatt--tools--custom--permission_policy--always_allow"></a>
### Nested Schema for `tools.custom.permission_policy.always_allow`


<a id="nestedatt--tools--custom--permission_policy--always_ask"></a>
### Nested Schema for `tools.custom.permission_policy.always_ask`


<a id="nestedatt--tools--custom--permission_policy--auto"></a>
### Nested Schema for `tools.custom.permission_policy.auto`




<a id="nestedatt--tools--mcp_toolset"></a>
### Nested Schema for `tools.mcp_toolset`

Read-Only:

- `configs` (Attributes List) (see [below for nested schema](#nestedatt--tools--mcp_toolset--configs))
- `default_config` (Attributes) Resolved default configuration for all tools from an MCP server. (see [below for nested schema](#nestedatt--tools--mcp_toolset--default_config))
- `mcp_server_name` (String)

<a id="nestedatt--tools--mcp_toolset--configs"></a>
### Nested Schema for `tools.mcp_toolset.configs`

Read-Only:

- `enabled` (Boolean)
- `name` (String)
- `permission_policy` (Attributes) Permission policy for tool execution. (see [below for nested schema](#nestedatt--tools--mcp_toolset--configs--permission_policy))

<a id="nestedatt--tools--mcp_toolset--configs--permission_policy"></a>
### Nested Schema for `tools.mcp_toolset.configs.permission_policy`

Read-Only:

- `always_allow` (Attributes) (see [below for nested schema](#nestedatt--tools--mcp_toolset--configs--permission_policy--always_allow))
- `always_ask` (Attributes) (see [below for nested schema](#nestedatt--tools--mcp_toolset--configs--permission_policy--always_ask))
- `auto` (Attributes) (see [below for nested schema](#nestedatt--tools--mcp_toolset--configs--permission_policy--auto))

<a id="nestedatt--tools--mcp_toolset--configs--permission_policy--always_allow"></a>
### Nested Schema for `tools.mcp_toolset.configs.permission_policy.always_allow`


<a id="nestedatt--tools--mcp_toolset--configs--permission_policy--always_ask"></a>
### Nested Schema for `tools.mcp_toolset.configs.permission_policy.always_ask`


<a id="nestedatt--tools--mcp_toolset--configs--permission_policy--auto"></a>
### Nested Schema for `tools.mcp_toolset.configs.permission_policy.auto`




<a id="nestedatt--tools--mcp_toolset--default_config"></a>
### Nested Schema for `tools.mcp_toolset.default_config`

Read-Only:

- `enabled` (Boolean)
- `permission_policy` (Attributes) Permission policy for tool execution. (see [below for nested schema](#nestedatt--tools--mcp_toolset--default_config--permission_policy))

<a id="nestedatt--tools--mcp_toolset--default_config--permission_policy"></a>
### Nested Schema for `tools.mcp_toolset.default_config.permission_policy`

Read-Only:

- `always_allow` (Attributes) (see [below for nested schema](#nestedatt--tools--mcp_toolset--default_config--permission_policy--always_allow))
- `always_ask` (Attributes) (see [below for nested schema](#nestedatt--tools--mcp_toolset--default_config--permission_policy--always_ask))
- `auto` (Attributes) (see [below for nested schema](#nestedatt--tools--mcp_toolset--default_config--permission_policy--auto))

<a id="nestedatt--tools--mcp_toolset--default_config--permission_policy--always_allow"></a>
### Nested Schema for `tools.mcp_toolset.default_config.permission_policy.always_allow`


<a id="nestedatt--tools--mcp_toolset--default_config--permission_policy--always_ask"></a>
### Nested Schema for `tools.mcp_toolset.default_config.permission_policy.always_ask`


<a id="nestedatt--tools--mcp_toolset--default_config--permission_policy--auto"></a>
### Nested Schema for `tools.mcp_toolset.default_config.permission_policy.auto`





<a id="nestedatt--tools--memory_toolset_20261030"></a>
### Nested Schema for `tools.memory_toolset_20261030`

Read-Only:

- `configs` (Attributes List) The entries the request sent, in its order. Empty if it sent none. (see [below for nested schema](#nestedatt--tools--memory_toolset_20261030--configs))
- `default_config` (Attributes) Resolved default configuration for agent tools. (see [below for nested schema](#nestedatt--tools--memory_toolset_20261030--default_config))

<a id="nestedatt--tools--memory_toolset_20261030--configs"></a>
### Nested Schema for `tools.memory_toolset_20261030.configs`

Read-Only:

- `enabled` (Boolean)
- `name` (String) Memory tool identifier. `memory_list`, `memory_read` and `memory_search` read. `memory_write`, `memory_str_replace`, `memory_append` and `memory_delete` write.
Available values: "memory_list", "memory_read", "memory_search", "memory_write", "memory_str_replace", "memory_append", "memory_delete".
- `permission_policy` (Attributes) Permission policy for tool execution. (see [below for nested schema](#nestedatt--tools--memory_toolset_20261030--configs--permission_policy))
- `type` (String) The same value as `name`.
Available values: "memory_list", "memory_read", "memory_search", "memory_write", "memory_str_replace", "memory_append", "memory_delete".

<a id="nestedatt--tools--memory_toolset_20261030--configs--permission_policy"></a>
### Nested Schema for `tools.memory_toolset_20261030.configs.permission_policy`

Read-Only:

- `always_allow` (Attributes) (see [below for nested schema](#nestedatt--tools--memory_toolset_20261030--configs--permission_policy--always_allow))
- `always_ask` (Attributes) (see [below for nested schema](#nestedatt--tools--memory_toolset_20261030--configs--permission_policy--always_ask))
- `auto` (Attributes) (see [below for nested schema](#nestedatt--tools--memory_toolset_20261030--configs--permission_policy--auto))

<a id="nestedatt--tools--memory_toolset_20261030--configs--permission_policy--always_allow"></a>
### Nested Schema for `tools.memory_toolset_20261030.configs.permission_policy.always_allow`


<a id="nestedatt--tools--memory_toolset_20261030--configs--permission_policy--always_ask"></a>
### Nested Schema for `tools.memory_toolset_20261030.configs.permission_policy.always_ask`


<a id="nestedatt--tools--memory_toolset_20261030--configs--permission_policy--auto"></a>
### Nested Schema for `tools.memory_toolset_20261030.configs.permission_policy.auto`




<a id="nestedatt--tools--memory_toolset_20261030--default_config"></a>
### Nested Schema for `tools.memory_toolset_20261030.default_config`

Read-Only:

- `enabled` (Boolean)
- `permission_policy` (Attributes) Permission policy for tool execution. (see [below for nested schema](#nestedatt--tools--memory_toolset_20261030--default_config--permission_policy))

<a id="nestedatt--tools--memory_toolset_20261030--default_config--permission_policy"></a>
### Nested Schema for `tools.memory_toolset_20261030.default_config.permission_policy`

Read-Only:

- `always_allow` (Attributes) (see [below for nested schema](#nestedatt--tools--memory_toolset_20261030--default_config--permission_policy--always_allow))
- `always_ask` (Attributes) (see [below for nested schema](#nestedatt--tools--memory_toolset_20261030--default_config--permission_policy--always_ask))
- `auto` (Attributes) (see [below for nested schema](#nestedatt--tools--memory_toolset_20261030--default_config--permission_policy--auto))

<a id="nestedatt--tools--memory_toolset_20261030--default_config--permission_policy--always_allow"></a>
### Nested Schema for `tools.memory_toolset_20261030.default_config.permission_policy.always_allow`


<a id="nestedatt--tools--memory_toolset_20261030--default_config--permission_policy--always_ask"></a>
### Nested Schema for `tools.memory_toolset_20261030.default_config.permission_policy.always_ask`


<a id="nestedatt--tools--memory_toolset_20261030--default_config--permission_policy--auto"></a>
### Nested Schema for `tools.memory_toolset_20261030.default_config.permission_policy.auto`
