---
# generated by https://github.com/hashicorp/terraform-plugin-docs
page_title: "anthropic_beta_bedrock_agents Data Source - Anthropic"
subcategory: ""
description: |-
  
---

# anthropic_beta_bedrock_agents (Data Source)





<!-- schema generated by tfplugindocs -->
## Schema

### Optional

- `betas` (List of String) Values to send in the `anthropic-beta` header, in addition to `managed-agents-2026-04-01` (always sent) and the provider's `betas`.
- `created_at_gte` (String) Return agents created at or after this time (inclusive).
- `created_at_lte` (String) Return agents created at or before this time (inclusive).
- `include_archived` (Boolean) Include archived agents in results. Defaults to false.
- `max_items` (Number) Maximum number of items to fetch. If unset or 0, all items are fetched.

### Read-Only

- `items` (Attributes List) The items returned by the data source (see [below for nested schema](#nestedatt--items))

<a id="nestedatt--items"></a>
### Nested Schema for `items`

Read-Only:

- `archived_at` (String) When the agent was archived. Null if not archived.
- `created_at` (String) When version 1 was created. The same on every version.
- `id` (String) Unique identifier of the agent.
- `model` (Attributes) Model the agent uses. A list returns only the model's `id`. (see [below for nested schema](#nestedatt--items--model))
- `name` (String) Human-readable name of the agent.
- `resource_arn` (String) ARN of the agent itself, not of an IAM role. It never changes. Null for an agent that was created without one.
- `updated_at` (String) When this version was written.
- `version` (Number) The version of the agent that this item shows. In the list of agents, it is the agent's current version. In the list of an agent's versions, each item shows a different version. Starts at 1 and increments when an update changes the agent.

<a id="nestedatt--items--model"></a>
### Nested Schema for `items.model`

Read-Only:

- `id` (String) The model that will power your agent.

See [models](https://docs.anthropic.com/en/docs/models-overview) for additional details and options.
