---
# generated by https://github.com/hashicorp/terraform-plugin-docs
page_title: "anthropic_beta_bedrock_memories Data Source - Anthropic"
subcategory: ""
description: |-
  
---

# anthropic_beta_bedrock_memories (Data Source)





<!-- schema generated by tfplugindocs -->
## Schema

### Required

- `memory_store_id` (String) The ID of the memory store to list memories from (`memstore_...`).

### Optional

- `betas` (List of String) Values to send in the `anthropic-beta` header, in addition to `managed-agents-2026-04-01` (always sent) and the provider's `betas`.
- `depth` (Number) How far below `path_prefix` to list. Defaults to `0`, which lists every memory below the prefix.

Pass `1` to list only the direct children. Deeper memories are then grouped into `memory_prefix` items.
- `max_items` (Number) Maximum number of items to fetch. If unset or 0, all items are fetched.
- `path_prefix` (String) Return only memories whose path starts with this prefix, such as `/notes/`. This value appears in request URLs. Do not include secrets or personally identifiable information.

Omit it to list the whole store. The prefix must end with `/` and matches whole segments, so `/notes/` matches `/notes/todo.md` but not `/notes-archive/todo.md`.
- `view` (String) Whether each memory in the response includes `content`. Defaults to `basic`, which sets it to `null`.

With `full`, a page holds at most 20 items.
Available values: "basic", "full".

### Read-Only

- `items` (Attributes List) The items returned by the data source (see [below for nested schema](#nestedatt--items))

<a id="nestedatt--items"></a>
### Nested Schema for `items`

Read-Only:

- `content` (String) The memory's UTF-8 text content, or `null` when the response uses `view=basic`.

The maximum size is 100 kB (102,400 bytes).
- `content_sha256` (String) Lowercase hex SHA-256 digest of the UTF-8 `content` bytes (64 characters). The server applies no normalization, so clients can compute the same hash locally for staleness checks and as the value for a `content_sha256` precondition on update. Always populated, regardless of `view`.
- `content_size_bytes` (Number) The size of the memory's `content` in UTF-8 bytes. It is set regardless of `view`.
- `created_at` (String) When this memory was created, in RFC 3339 format.
- `id` (String) The unique ID of the memory (`mem_...`). It stays the same when the memory's path changes.

To retrieve, update, or delete the memory, pass this ID.
- `memory_store_id` (String) ID of the memory store this memory belongs to (a `memstore_...` value).
- `memory_version_id` (String) The ID of the memory version that holds the memory's current content (`memver_...`).

Memory versions don't have a flag that marks the latest one. Compare their IDs with this field instead.

See the [memory guide](https://platform.claude.com/docs/en/managed-agents/memory#audit-memory-changes) to learn more about memory versions.
- `path` (String) Hierarchical path of the memory within the store, e.g. `/projects/foo/notes.md`. Always starts with `/`. Paths are case-sensitive and unique within a store. Maximum 1,024 bytes.
- `type` (String) Available values: "memory", "memory_prefix".
- `updated_at` (String) When the memory was last changed, in RFC 3339.

To find out who made the change, look at `created_by` on the memory version that `memory_version_id` references.
