---
# generated by https://github.com/hashicorp/terraform-plugin-docs
page_title: "anthropic_beta_bedrock_memory Data Source - Anthropic"
subcategory: ""
description: |-
  A text document at a path inside a memory store.
  content is null when the response uses view=basic. content_size_bytes and content_sha256 are always set, so you can detect changes without fetching the content. To retrieve, update, or delete a memory, pass its ID, which stays the same when its path changes.
  See the memory guide https://platform.claude.com/docs/en/managed-agents/memory#view-and-edit-memories to learn more about working with memories.
---

# anthropic_beta_bedrock_memory (Data Source)

A text document at a path inside a memory store.

`content` is `null` when the response uses `view=basic`. `content_size_bytes` and `content_sha256` are always set, so you can detect changes without fetching the content. To retrieve, update, or delete a memory, pass its ID, which stays the same when its path changes.

See the [memory guide](https://platform.claude.com/docs/en/managed-agents/memory#view-and-edit-memories) to learn more about working with memories.



<!-- schema generated by tfplugindocs -->
## Schema

### Required

- `memory_store_id` (String) The ID of the memory store that holds the memory (`memstore_...`).

### Optional

- `betas` (List of String) Values to send in the `anthropic-beta` header, in addition to `managed-agents-2026-04-01` (always sent) and the provider's `betas`.
- `find_one_by` (Attributes) (see [below for nested schema](#nestedatt--find_one_by))
- `memory_id` (String) The ID of the memory to retrieve (`mem_...`).
- `view` (String) Whether a `memory` or `memory_version` in the response includes its `content`. Defaults to `full` on retrieve operations and to `basic` on list, create, and update operations.

With `full`, list operations return at most 20 items per page.
Available values: "basic", "full".

### Read-Only

- `content` (String) The memory's UTF-8 text content, or `null` when the response uses `view=basic`.

The maximum size is 100 kB (102,400 bytes).
- `content_sha256` (String) Lowercase hex SHA-256 digest of the UTF-8 `content` bytes (64 characters). The server applies no normalization, so clients can compute the same hash locally for staleness checks and as the value for a `content_sha256` precondition on update. Always populated, regardless of `view`.
- `content_size_bytes` (Number) The size of the memory's `content` in UTF-8 bytes. It is set regardless of `view`.
- `created_at` (String) When this memory was created, in RFC 3339 format.
- `id` (String) The ID of the memory to retrieve (`mem_...`).
- `memory_version_id` (String) The ID of the memory version that holds the memory's current content (`memver_...`).

Memory versions don't have a flag that marks the latest one. Compare their IDs with this field instead.

See the [memory guide](https://platform.claude.com/docs/en/managed-agents/memory#audit-memory-changes) to learn more about memory versions.
- `path` (String) Hierarchical path of the memory within the store, e.g. `/projects/foo/notes.md`. Always starts with `/`. Paths are case-sensitive and unique within a store. Maximum 1,024 bytes.
- `updated_at` (String) When the memory was last changed, in RFC 3339.

To find out who made the change, look at `created_by` on the memory version that `memory_version_id` references.

<a id="nestedatt--find_one_by"></a>
### Nested Schema for `find_one_by`

Optional:

- `depth` (Number) How far below `path_prefix` to list. Defaults to `0`, which lists every memory below the prefix.

Pass `1` to list only the direct children. Deeper memories are then grouped into `memory_prefix` items.
- `path_prefix` (String) Return only memories whose path starts with this prefix, such as `/notes/`. This value appears in request URLs. Do not include secrets or personally identifiable information.

Omit it to list the whole store. The prefix must end with `/` and matches whole segments, so `/notes/` matches `/notes/todo.md` but not `/notes-archive/todo.md`.
- `view` (String) Whether each memory in the response includes `content`. Defaults to `basic`, which sets it to `null`.

With `full`, a page holds at most 20 items.
Available values: "basic", "full".
