---
# generated by https://github.com/hashicorp/terraform-plugin-docs
page_title: "anthropic_beta_bedrock_memory_store Data Source - Anthropic"
subcategory: ""
description: |-
  A memory_store on Amazon Bedrock: a named container for agent memories. Attach a store to a session via resources[].
---

# anthropic_beta_bedrock_memory_store (Data Source)

A `memory_store` on Amazon Bedrock: a named container for agent memories. Attach a store to a session via `resources[]`.



<!-- schema generated by tfplugindocs -->
## Schema

### Required

- `memory_store_id` (String) The ID of the memory store to retrieve (`memstore_...`).

### Optional

- `betas` (List of String) Values to send in the `anthropic-beta` header, in addition to `managed-agents-2026-04-01` (always sent) and the provider's `betas`.

### Read-Only

- `archived_at` (String) When the memory store was archived. Null if it hasn't been.
- `backend` (Attributes) Where the store's memories are kept. It never changes. (see [below for nested schema](#nestedatt--backend))
- `created_at` (String) When the memory store was created.
- `created_by` (Attributes) The caller that created the memory store. Null when no creator was recorded. (see [below for nested schema](#nestedatt--created_by))
- `description` (String) Free-text description of what the store contains. Empty string when unset.
- `id` (String) The ID of the memory store to retrieve (`memstore_...`).
- `metadata` (Map of String) Key-value pairs for your own use.
- `name` (String) Human-readable name for the store.
- `resource_arn` (String) ARN of the memory store itself, not of an IAM role. It never changes. Null for a store that was created without one.
- `updated_at` (String) When the memory store was last changed. Archiving the store sets it too, the first time only.

<a id="nestedatt--backend"></a>
### Nested Schema for `backend`

Read-Only:

- `managed` (Attributes) (see [below for nested schema](#nestedatt--backend--managed))

<a id="nestedatt--backend--managed"></a>
### Nested Schema for `backend.managed`



<a id="nestedatt--created_by"></a>
### Nested Schema for `created_by`

Read-Only:

- `iam_user_actor` (Attributes) (see [below for nested schema](#nestedatt--created_by--iam_user_actor))
- `person_actor` (Attributes) (see [below for nested schema](#nestedatt--created_by--person_actor))
- `role_actor` (Attributes) (see [below for nested schema](#nestedatt--created_by--role_actor))
- `root_user_actor` (Attributes) (see [below for nested schema](#nestedatt--created_by--root_user_actor))

<a id="nestedatt--created_by--iam_user_actor"></a>
### Nested Schema for `created_by.iam_user_actor`

Read-Only:

- `arn` (String) The IAM user's ARN at the time of the request. Renaming the user changes its ARN and not its ID.
- `iam_user_id` (String) The IAM user's unique ID.


<a id="nestedatt--created_by--person_actor"></a>
### Nested Schema for `created_by.person_actor`

Read-Only:

- `issuer` (String) The person's identity provider.
- `subject` (String) The person's subject at that identity provider.


<a id="nestedatt--created_by--role_actor"></a>
### Nested Schema for `created_by.role_actor`

Read-Only:

- `arn` (String) The IAM role's ARN.
- `role_id` (String) The IAM role's unique ID.


<a id="nestedatt--created_by--root_user_actor"></a>
### Nested Schema for `created_by.root_user_actor`

Read-Only:

- `arn` (String) The root user's ARN.
