---
# generated by https://github.com/hashicorp/terraform-plugin-docs
page_title: "anthropic_beta_bedrock_memory_stores Data Source - Anthropic"
subcategory: ""
description: |-
  
---

# anthropic_beta_bedrock_memory_stores (Data Source)





<!-- schema generated by tfplugindocs -->
## Schema

### Optional

- `betas` (List of String) Values to send in the `anthropic-beta` header, in addition to `managed-agents-2026-04-01` (always sent) and the provider's `betas`.
- `created_at_gte` (String) Return only memory stores created at or after this time (inclusive).
- `created_at_lte` (String) Return only memory stores created at or before this time.
- `created_by_me` (Boolean) When true, returns only memory stores that the caller created. Default: false.
- `include_archived` (Boolean) Include archived stores in results. Defaults to false.
- `max_items` (Number) Maximum number of items to fetch. If unset or 0, all items are fetched.

### Read-Only

- `items` (Attributes List) The items returned by the data source (see [below for nested schema](#nestedatt--items))

<a id="nestedatt--items"></a>
### Nested Schema for `items`

Read-Only:

- `archived_at` (String) When the memory store was archived. Null if it hasn't been.
- `created_at` (String) When the memory store was created.
- `created_by_me` (Boolean) True when the caller that made this list request created the memory store. Otherwise false.
- `id` (String) The unique ID of the memory store (`memstore_...`). Use it to attach the store to a session.
- `name` (String) Human-readable name for the store.
- `resource_arn` (String) ARN of the memory store itself, not of an IAM role. It never changes. Null for a store that was created without one.
- `updated_at` (String) When the memory store was last changed. Archiving the store sets it too, the first time only.
