---
# generated by https://github.com/hashicorp/terraform-plugin-docs
page_title: "anthropic_beta_claude_tag_bundle Data Source - Anthropic"
subcategory: ""
description: |-
  A named set of access that Claude can use in a Slack channel or a Slack workspace: connectors, Plugins, repositories, credentials, and domains. You can create and edit a Bundle in claude.ai or through this API. You can change its connectors or delete the Bundle only in claude.ai.
---

# anthropic_beta_claude_tag_bundle (Data Source)

A named set of access that Claude can use in a Slack channel or a Slack workspace: connectors, Plugins, repositories, credentials, and domains. You can create and edit a Bundle in claude.ai or through this API. You can change its connectors or delete the Bundle only in claude.ai.



<!-- schema generated by tfplugindocs -->
## Schema

### Required

- `bundle_id` (String) The Bundle's identifier, starting with `capp_`.

### Optional

- `betas` (List of String) Values to send in the `anthropic-beta` header, in addition to `experimental-claude-tag-2026-10-21` (always sent) and the provider's `betas`.

### Read-Only

- `created_at` (String) Time the Bundle was created.
- `description` (String) What the Bundle is for. Null when it has none.
- `display_name` (String) The Bundle's name. Always set.
- `id` (String) The Bundle's identifier, starting with `capp_`.
- `instructions` (String) Instructions for Claude, added to the instructions of every session that can use the Bundle. Null when it has none.
- `updated_at` (String) Time of the last change to the Bundle.
