---
# generated by https://github.com/hashicorp/terraform-plugin-docs
page_title: "anthropic_beta_claude_tag_bundle_target Data Source - Anthropic"
subcategory: ""
description: |-
  One Bundle attached to one Slack channel or one Slack workspace. More types of target can be added.
---

# anthropic_beta_claude_tag_bundle_target (Data Source)

One Bundle attached to one Slack channel or one Slack workspace. More types of target can be added.



<!-- schema generated by tfplugindocs -->
## Schema

### Required

- `bundle_id` (String) The Bundle's identifier, starting with `capp_`.
- `target_id` (String) The Bundle Target's identifier, starting with `btgt_`. Attach Bundle and List Bundle Targets return it. It is never the identifier of the channel or workspace.

### Optional

- `betas` (List of String) Values to send in the `anthropic-beta` header, in addition to `experimental-claude-tag-2026-10-21` (always sent) and the provider's `betas`.

### Read-Only

- `created_at` (String) Time the Bundle was attached.
- `id` (String) The Bundle Target's identifier, starting with `btgt_`. Attach Bundle and List Bundle Targets return it. It is never the identifier of the channel or workspace.
- `slack_channel_id` (String) The identifier of the Slack channel the Bundle is attached to, starting with `slch_`. It is the channel object's `id`, not Slack's `channel_id`.
- `slack_workspace_id` (String) The identifier of the Slack workspace the Bundle is attached to, starting with `slws_`.
- `type` (String) Available values: "slack_channel", "slack_workspace".
