---
# generated by https://github.com/hashicorp/terraform-plugin-docs
page_title: "anthropic_beta_claude_tag_bundle_targets Data Source - Anthropic"
subcategory: ""
description: |-
  
---

# anthropic_beta_claude_tag_bundle_targets (Data Source)





<!-- schema generated by tfplugindocs -->
## Schema

### Required

- `bundle_id` (String) The Bundle's identifier, starting with `capp_`.

### Optional

- `betas` (List of String) Values to send in the `anthropic-beta` header, in addition to `experimental-claude-tag-2026-10-21` (always sent) and the provider's `betas`.
- `max_items` (Number) Maximum number of items to fetch. If unset or 0, all items are fetched.

### Read-Only

- `items` (Attributes List) The items returned by the data source (see [below for nested schema](#nestedatt--items))

<a id="nestedatt--items"></a>
### Nested Schema for `items`

Read-Only:

- `created_at` (String) Time the Bundle was attached.
- `id` (String) The Bundle Target's identifier. Starts with `btgt_`. No two Bundle Targets have the same one, and the same Bundle and target always give the same one, also after a detach and a new attach. It is opaque.
- `slack_channel_id` (String) The identifier of the Slack channel the Bundle is attached to, starting with `slch_`. It is the channel object's `id`, not Slack's `channel_id`.
- `slack_workspace_id` (String) The identifier of the Slack workspace the Bundle is attached to, starting with `slws_`.
- `type` (String) Available values: "slack_channel", "slack_workspace".
