---
# generated by https://github.com/hashicorp/terraform-plugin-docs
page_title: "anthropic_beta_claude_tag_bundles Data Source - Anthropic"
subcategory: ""
description: |-
  
---

# anthropic_beta_claude_tag_bundles (Data Source)





<!-- schema generated by tfplugindocs -->
## Schema

### Optional

- `betas` (List of String) Values to send in the `anthropic-beta` header, in addition to `experimental-claude-tag-2026-10-21` (always sent) and the provider's `betas`.
- `max_items` (Number) Maximum number of items to fetch. If unset or 0, all items are fetched.

### Read-Only

- `items` (Attributes List) The items returned by the data source (see [below for nested schema](#nestedatt--items))

<a id="nestedatt--items"></a>
### Nested Schema for `items`

Read-Only:

- `created_at` (String) Time the Bundle was created.
- `description` (String) What the Bundle is for. Null when it has none.
- `display_name` (String) The Bundle's name. Always set.
- `id` (String) The Bundle's identifier. Starts with `capp_`.
- `instructions` (String) Instructions for Claude, added to the instructions of every session that can use the Bundle. Null when it has none.
- `updated_at` (String) Time of the last change to the Bundle.
