---
# generated by https://github.com/hashicorp/terraform-plugin-docs
page_title: "anthropic_beta_claude_tag_slack_channel Data Source - Anthropic"
subcategory: ""
description: |-
  A Slack channel set up for Claude Tag, with the settings it stores or, with include_inherited, the settings that apply in it.
---

# anthropic_beta_claude_tag_slack_channel (Data Source)

A Slack channel set up for Claude Tag, with the settings it stores or, with `include_inherited`, the settings that apply in it.



<!-- schema generated by tfplugindocs -->
## Schema

### Optional

- `betas` (List of String) Values to send in the `anthropic-beta` header, in addition to `experimental-claude-tag-2026-10-21` (always sent) and the provider's `betas`.
- `find_one_by` (Attributes) (see [below for nested schema](#nestedatt--find_one_by))
- `id` (String) The channel's identifier, starting with `slch_`.
- `include_inherited` (Boolean) When `true`, `settings` holds what applies in the channel once the settings levels above it are taken into account, and every member of `sources` names the level a value comes from. When `false` or left out, `settings` holds what the channel itself stores.

### Read-Only

- `created_at` (String) Time the channel was set up, by whichever route. It does not change for as long as `id` does not.
- `settings` (Attributes) What the channel itself stores or, with `include_inherited`, what applies in it. `sources` says which. (see [below for nested schema](#nestedatt--settings))
- `slack` (Attributes) Slack's own identifiers for the channel. (see [below for nested schema](#nestedatt--slack))
- `sources` (Attributes) For each setting, the settings level its value in `settings` comes from. (see [below for nested schema](#nestedatt--sources))
- `updated_at` (String) Time Claude Tag's record of the channel last changed. It moves on every change to a setting, and can also move when something no response holds changes, so a later value says to read the channel again, not that a setting changed. Attaching or detaching a Bundle does not by itself move it.

<a id="nestedatt--find_one_by"></a>
### Nested Schema for `find_one_by`

Required:

- `slack_workspace_id` (String) The Slack workspace whose channels to list: Slack's identifier for it, as in the channel object's `slack.workspace_id`, not the workspace object's `id`.

Optional:

- `slack_channel_id` (String) Slack's identifier for one channel of that workspace, as in the channel object's `slack.channel_id`. It is not the channel object's `id`. With it `data` holds that channel alone, or nothing when the channel is not set up.


<a id="nestedatt--settings"></a>
### Nested Schema for `settings`

Read-Only:

- `enabled` (Boolean) Whether Claude is on. The nearest settings level that sets it decides.
- `environment_id` (String) The environment Claude's sessions run in, starting with `env_`, or the identifier of a self-hosted runner pool, starting with `ccpool_`. The nearest settings level that sets it decides.
- `guest_policy` (Attributes) What Claude does in a channel while a Slack guest is in it. The nearest settings level that sets it decides. (see [below for nested schema](#nestedatt--settings--guest_policy))
- `instructions` (String) Instructions for Claude. Instructions add up: the text of every settings level that sets it is joined, broadest first.
- `model` (String) The model Claude uses: a model identifier or the name of a model line. The nearest settings level that sets it decides. When none does, Claude uses the product's default model.
- `reply_mode` (Attributes) How Claude takes part in the channel. Only a channel stores one, and no settings level passes one on, so it is always null on a workspace. Null on a channel means the channel stores none yet: Claude then follows the reply mode chosen in Slack, if one was, else `automatic`. A stored reply mode can be changed but never cleared. (see [below for nested schema](#nestedatt--settings--reply_mode))

<a id="nestedatt--settings--guest_policy"></a>
### Nested Schema for `settings.guest_policy`

Read-Only:

- `allow` (Attributes) (see [below for nested schema](#nestedatt--settings--guest_policy--allow))
- `channel_only` (Attributes) (see [below for nested schema](#nestedatt--settings--guest_policy--channel_only))
- `restrict` (Attributes) (see [below for nested schema](#nestedatt--settings--guest_policy--restrict))

<a id="nestedatt--settings--guest_policy--allow"></a>
### Nested Schema for `settings.guest_policy.allow`


<a id="nestedatt--settings--guest_policy--channel_only"></a>
### Nested Schema for `settings.guest_policy.channel_only`


<a id="nestedatt--settings--guest_policy--restrict"></a>
### Nested Schema for `settings.guest_policy.restrict`



<a id="nestedatt--settings--reply_mode"></a>
### Nested Schema for `settings.reply_mode`

Read-Only:

- `always_awake` (Attributes) (see [below for nested schema](#nestedatt--settings--reply_mode--always_awake))
- `automatic` (Attributes) (see [below for nested schema](#nestedatt--settings--reply_mode--automatic))
- `mention_only` (Attributes) (see [below for nested schema](#nestedatt--settings--reply_mode--mention_only))
- `thread` (Attributes) (see [below for nested schema](#nestedatt--settings--reply_mode--thread))

<a id="nestedatt--settings--reply_mode--always_awake"></a>
### Nested Schema for `settings.reply_mode.always_awake`


<a id="nestedatt--settings--reply_mode--automatic"></a>
### Nested Schema for `settings.reply_mode.automatic`


<a id="nestedatt--settings--reply_mode--mention_only"></a>
### Nested Schema for `settings.reply_mode.mention_only`


<a id="nestedatt--settings--reply_mode--thread"></a>
### Nested Schema for `settings.reply_mode.thread`




<a id="nestedatt--slack"></a>
### Nested Schema for `slack`

Read-Only:

- `channel_id` (String) Slack's identifier for the channel, starting with `C` or `G`, such as `C0456EFGH`.
- `workspace_id` (String) Slack's identifier for the workspace the channel is in, starting with `T`, such as `T0123ABCD`.


<a id="nestedatt--sources"></a>
### Nested Schema for `sources`

Read-Only:

- `enabled` (Attributes) The settings level `enabled` comes from. (see [below for nested schema](#nestedatt--sources--enabled))
- `environment_id` (Attributes) The settings level `environment_id` comes from. (see [below for nested schema](#nestedatt--sources--environment_id))
- `guest_policy` (Attributes) The settings level `guest_policy` comes from. (see [below for nested schema](#nestedatt--sources--guest_policy))
- `instructions` (Attributes List) Every settings level that contributes text to `instructions`, broadest first, in the order their text is joined. Empty when none does. (see [below for nested schema](#nestedatt--sources--instructions))
- `model` (Attributes) The settings level `model` comes from. (see [below for nested schema](#nestedatt--sources--model))
- `reply_mode` (Attributes) The settings level `reply_mode` comes from: the channel when it stores one. With `include_inherited=true` and no stored mode it is `default`. (see [below for nested schema](#nestedatt--sources--reply_mode))

<a id="nestedatt--sources--enabled"></a>
### Nested Schema for `sources.enabled`

Read-Only:

- `default` (Attributes) (see [below for nested schema](#nestedatt--sources--enabled--default))
- `slack_channel` (Attributes) (see [below for nested schema](#nestedatt--sources--enabled--slack_channel))
- `slack_default` (Attributes) (see [below for nested schema](#nestedatt--sources--enabled--slack_default))
- `slack_grid_channel` (Attributes) (see [below for nested schema](#nestedatt--sources--enabled--slack_grid_channel))
- `slack_parent_channel` (Attributes) (see [below for nested schema](#nestedatt--sources--enabled--slack_parent_channel))
- `slack_workspace` (Attributes) (see [below for nested schema](#nestedatt--sources--enabled--slack_workspace))

<a id="nestedatt--sources--enabled--default"></a>
### Nested Schema for `sources.enabled.default`


<a id="nestedatt--sources--enabled--slack_channel"></a>
### Nested Schema for `sources.enabled.slack_channel`

Read-Only:

- `slack_channel_id` (String) The channel's identifier, starting with `slch_`.


<a id="nestedatt--sources--enabled--slack_default"></a>
### Nested Schema for `sources.enabled.slack_default`


<a id="nestedatt--sources--enabled--slack_grid_channel"></a>
### Nested Schema for `sources.enabled.slack_grid_channel`

Read-Only:

- `slack` (Attributes) Slack's own identifiers for the channel under that other workspace. (see [below for nested schema](#nestedatt--sources--enabled--slack_grid_channel--slack))

<a id="nestedatt--sources--enabled--slack_grid_channel--slack"></a>
### Nested Schema for `sources.enabled.slack_grid_channel.slack`

Read-Only:

- `channel_id` (String) Slack's identifier for the channel, starting with `C` or `G`, such as `C0456EFGH`.
- `workspace_id` (String) Slack's identifier for the workspace the channel is in, starting with `T`, such as `T0123ABCD`.



<a id="nestedatt--sources--enabled--slack_parent_channel"></a>
### Nested Schema for `sources.enabled.slack_parent_channel`

Read-Only:

- `slack_channel_id` (String) The parent channel's identifier, starting with `slch_`.


<a id="nestedatt--sources--enabled--slack_workspace"></a>
### Nested Schema for `sources.enabled.slack_workspace`

Read-Only:

- `slack_workspace_id` (String) The workspace's identifier, starting with `slws_`.



<a id="nestedatt--sources--environment_id"></a>
### Nested Schema for `sources.environment_id`

Read-Only:

- `default` (Attributes) (see [below for nested schema](#nestedatt--sources--environment_id--default))
- `slack_channel` (Attributes) (see [below for nested schema](#nestedatt--sources--environment_id--slack_channel))
- `slack_default` (Attributes) (see [below for nested schema](#nestedatt--sources--environment_id--slack_default))
- `slack_grid_channel` (Attributes) (see [below for nested schema](#nestedatt--sources--environment_id--slack_grid_channel))
- `slack_parent_channel` (Attributes) (see [below for nested schema](#nestedatt--sources--environment_id--slack_parent_channel))
- `slack_workspace` (Attributes) (see [below for nested schema](#nestedatt--sources--environment_id--slack_workspace))

<a id="nestedatt--sources--environment_id--default"></a>
### Nested Schema for `sources.environment_id.default`


<a id="nestedatt--sources--environment_id--slack_channel"></a>
### Nested Schema for `sources.environment_id.slack_channel`

Read-Only:

- `slack_channel_id` (String) The channel's identifier, starting with `slch_`.


<a id="nestedatt--sources--environment_id--slack_default"></a>
### Nested Schema for `sources.environment_id.slack_default`


<a id="nestedatt--sources--environment_id--slack_grid_channel"></a>
### Nested Schema for `sources.environment_id.slack_grid_channel`

Read-Only:

- `slack` (Attributes) Slack's own identifiers for the channel under that other workspace. (see [below for nested schema](#nestedatt--sources--environment_id--slack_grid_channel--slack))

<a id="nestedatt--sources--environment_id--slack_grid_channel--slack"></a>
### Nested Schema for `sources.environment_id.slack_grid_channel.slack`

Read-Only:

- `channel_id` (String) Slack's identifier for the channel, starting with `C` or `G`, such as `C0456EFGH`.
- `workspace_id` (String) Slack's identifier for the workspace the channel is in, starting with `T`, such as `T0123ABCD`.



<a id="nestedatt--sources--environment_id--slack_parent_channel"></a>
### Nested Schema for `sources.environment_id.slack_parent_channel`

Read-Only:

- `slack_channel_id` (String) The parent channel's identifier, starting with `slch_`.


<a id="nestedatt--sources--environment_id--slack_workspace"></a>
### Nested Schema for `sources.environment_id.slack_workspace`

Read-Only:

- `slack_workspace_id` (String) The workspace's identifier, starting with `slws_`.



<a id="nestedatt--sources--guest_policy"></a>
### Nested Schema for `sources.guest_policy`

Read-Only:

- `default` (Attributes) (see [below for nested schema](#nestedatt--sources--guest_policy--default))
- `slack_channel` (Attributes) (see [below for nested schema](#nestedatt--sources--guest_policy--slack_channel))
- `slack_default` (Attributes) (see [below for nested schema](#nestedatt--sources--guest_policy--slack_default))
- `slack_grid_channel` (Attributes) (see [below for nested schema](#nestedatt--sources--guest_policy--slack_grid_channel))
- `slack_parent_channel` (Attributes) (see [below for nested schema](#nestedatt--sources--guest_policy--slack_parent_channel))
- `slack_workspace` (Attributes) (see [below for nested schema](#nestedatt--sources--guest_policy--slack_workspace))

<a id="nestedatt--sources--guest_policy--default"></a>
### Nested Schema for `sources.guest_policy.default`


<a id="nestedatt--sources--guest_policy--slack_channel"></a>
### Nested Schema for `sources.guest_policy.slack_channel`

Read-Only:

- `slack_channel_id` (String) The channel's identifier, starting with `slch_`.


<a id="nestedatt--sources--guest_policy--slack_default"></a>
### Nested Schema for `sources.guest_policy.slack_default`


<a id="nestedatt--sources--guest_policy--slack_grid_channel"></a>
### Nested Schema for `sources.guest_policy.slack_grid_channel`

Read-Only:

- `slack` (Attributes) Slack's own identifiers for the channel under that other workspace. (see [below for nested schema](#nestedatt--sources--guest_policy--slack_grid_channel--slack))

<a id="nestedatt--sources--guest_policy--slack_grid_channel--slack"></a>
### Nested Schema for `sources.guest_policy.slack_grid_channel.slack`

Read-Only:

- `channel_id` (String) Slack's identifier for the channel, starting with `C` or `G`, such as `C0456EFGH`.
- `workspace_id` (String) Slack's identifier for the workspace the channel is in, starting with `T`, such as `T0123ABCD`.



<a id="nestedatt--sources--guest_policy--slack_parent_channel"></a>
### Nested Schema for `sources.guest_policy.slack_parent_channel`

Read-Only:

- `slack_channel_id` (String) The parent channel's identifier, starting with `slch_`.


<a id="nestedatt--sources--guest_policy--slack_workspace"></a>
### Nested Schema for `sources.guest_policy.slack_workspace`

Read-Only:

- `slack_workspace_id` (String) The workspace's identifier, starting with `slws_`.



<a id="nestedatt--sources--instructions"></a>
### Nested Schema for `sources.instructions`

Read-Only:

- `default` (Attributes) (see [below for nested schema](#nestedatt--sources--instructions--default))
- `slack_channel` (Attributes) (see [below for nested schema](#nestedatt--sources--instructions--slack_channel))
- `slack_default` (Attributes) (see [below for nested schema](#nestedatt--sources--instructions--slack_default))
- `slack_grid_channel` (Attributes) (see [below for nested schema](#nestedatt--sources--instructions--slack_grid_channel))
- `slack_parent_channel` (Attributes) (see [below for nested schema](#nestedatt--sources--instructions--slack_parent_channel))
- `slack_workspace` (Attributes) (see [below for nested schema](#nestedatt--sources--instructions--slack_workspace))

<a id="nestedatt--sources--instructions--default"></a>
### Nested Schema for `sources.instructions.default`


<a id="nestedatt--sources--instructions--slack_channel"></a>
### Nested Schema for `sources.instructions.slack_channel`

Read-Only:

- `slack_channel_id` (String) The channel's identifier, starting with `slch_`.


<a id="nestedatt--sources--instructions--slack_default"></a>
### Nested Schema for `sources.instructions.slack_default`


<a id="nestedatt--sources--instructions--slack_grid_channel"></a>
### Nested Schema for `sources.instructions.slack_grid_channel`

Read-Only:

- `slack` (Attributes) Slack's own identifiers for the channel under that other workspace. (see [below for nested schema](#nestedatt--sources--instructions--slack_grid_channel--slack))

<a id="nestedatt--sources--instructions--slack_grid_channel--slack"></a>
### Nested Schema for `sources.instructions.slack_grid_channel.slack`

Read-Only:

- `channel_id` (String) Slack's identifier for the channel, starting with `C` or `G`, such as `C0456EFGH`.
- `workspace_id` (String) Slack's identifier for the workspace the channel is in, starting with `T`, such as `T0123ABCD`.



<a id="nestedatt--sources--instructions--slack_parent_channel"></a>
### Nested Schema for `sources.instructions.slack_parent_channel`

Read-Only:

- `slack_channel_id` (String) The parent channel's identifier, starting with `slch_`.


<a id="nestedatt--sources--instructions--slack_workspace"></a>
### Nested Schema for `sources.instructions.slack_workspace`

Read-Only:

- `slack_workspace_id` (String) The workspace's identifier, starting with `slws_`.



<a id="nestedatt--sources--model"></a>
### Nested Schema for `sources.model`

Read-Only:

- `default` (Attributes) (see [below for nested schema](#nestedatt--sources--model--default))
- `slack_channel` (Attributes) (see [below for nested schema](#nestedatt--sources--model--slack_channel))
- `slack_default` (Attributes) (see [below for nested schema](#nestedatt--sources--model--slack_default))
- `slack_grid_channel` (Attributes) (see [below for nested schema](#nestedatt--sources--model--slack_grid_channel))
- `slack_parent_channel` (Attributes) (see [below for nested schema](#nestedatt--sources--model--slack_parent_channel))
- `slack_workspace` (Attributes) (see [below for nested schema](#nestedatt--sources--model--slack_workspace))

<a id="nestedatt--sources--model--default"></a>
### Nested Schema for `sources.model.default`


<a id="nestedatt--sources--model--slack_channel"></a>
### Nested Schema for `sources.model.slack_channel`

Read-Only:

- `slack_channel_id` (String) The channel's identifier, starting with `slch_`.


<a id="nestedatt--sources--model--slack_default"></a>
### Nested Schema for `sources.model.slack_default`


<a id="nestedatt--sources--model--slack_grid_channel"></a>
### Nested Schema for `sources.model.slack_grid_channel`

Read-Only:

- `slack` (Attributes) Slack's own identifiers for the channel under that other workspace. (see [below for nested schema](#nestedatt--sources--model--slack_grid_channel--slack))

<a id="nestedatt--sources--model--slack_grid_channel--slack"></a>
### Nested Schema for `sources.model.slack_grid_channel.slack`

Read-Only:

- `channel_id` (String) Slack's identifier for the channel, starting with `C` or `G`, such as `C0456EFGH`.
- `workspace_id` (String) Slack's identifier for the workspace the channel is in, starting with `T`, such as `T0123ABCD`.



<a id="nestedatt--sources--model--slack_parent_channel"></a>
### Nested Schema for `sources.model.slack_parent_channel`

Read-Only:

- `slack_channel_id` (String) The parent channel's identifier, starting with `slch_`.


<a id="nestedatt--sources--model--slack_workspace"></a>
### Nested Schema for `sources.model.slack_workspace`

Read-Only:

- `slack_workspace_id` (String) The workspace's identifier, starting with `slws_`.



<a id="nestedatt--sources--reply_mode"></a>
### Nested Schema for `sources.reply_mode`

Read-Only:

- `default` (Attributes) (see [below for nested schema](#nestedatt--sources--reply_mode--default))
- `slack_channel` (Attributes) (see [below for nested schema](#nestedatt--sources--reply_mode--slack_channel))
- `slack_default` (Attributes) (see [below for nested schema](#nestedatt--sources--reply_mode--slack_default))
- `slack_grid_channel` (Attributes) (see [below for nested schema](#nestedatt--sources--reply_mode--slack_grid_channel))
- `slack_parent_channel` (Attributes) (see [below for nested schema](#nestedatt--sources--reply_mode--slack_parent_channel))
- `slack_workspace` (Attributes) (see [below for nested schema](#nestedatt--sources--reply_mode--slack_workspace))

<a id="nestedatt--sources--reply_mode--default"></a>
### Nested Schema for `sources.reply_mode.default`


<a id="nestedatt--sources--reply_mode--slack_channel"></a>
### Nested Schema for `sources.reply_mode.slack_channel`

Read-Only:

- `slack_channel_id` (String) The channel's identifier, starting with `slch_`.


<a id="nestedatt--sources--reply_mode--slack_default"></a>
### Nested Schema for `sources.reply_mode.slack_default`


<a id="nestedatt--sources--reply_mode--slack_grid_channel"></a>
### Nested Schema for `sources.reply_mode.slack_grid_channel`

Read-Only:

- `slack` (Attributes) Slack's own identifiers for the channel under that other workspace. (see [below for nested schema](#nestedatt--sources--reply_mode--slack_grid_channel--slack))

<a id="nestedatt--sources--reply_mode--slack_grid_channel--slack"></a>
### Nested Schema for `sources.reply_mode.slack_grid_channel.slack`

Read-Only:

- `channel_id` (String) Slack's identifier for the channel, starting with `C` or `G`, such as `C0456EFGH`.
- `workspace_id` (String) Slack's identifier for the workspace the channel is in, starting with `T`, such as `T0123ABCD`.



<a id="nestedatt--sources--reply_mode--slack_parent_channel"></a>
### Nested Schema for `sources.reply_mode.slack_parent_channel`

Read-Only:

- `slack_channel_id` (String) The parent channel's identifier, starting with `slch_`.


<a id="nestedatt--sources--reply_mode--slack_workspace"></a>
### Nested Schema for `sources.reply_mode.slack_workspace`

Read-Only:

- `slack_workspace_id` (String) The workspace's identifier, starting with `slws_`.
