---
# generated by https://github.com/hashicorp/terraform-plugin-docs
page_title: "anthropic_beta_claude_tag_slack_channels Data Source - Anthropic"
subcategory: ""
description: |-
  
---

# anthropic_beta_claude_tag_slack_channels (Data Source)





<!-- schema generated by tfplugindocs -->
## Schema

### Required

- `slack_workspace_id` (String) The Slack workspace whose channels to list: Slack's identifier for it, as in the channel object's `slack.workspace_id`, not the workspace object's `id`.

### Optional

- `betas` (List of String) Values to send in the `anthropic-beta` header, in addition to `experimental-claude-tag-2026-10-21` (always sent) and the provider's `betas`.
- `include_inherited` (Boolean) When `true`, `settings` holds what applies in each channel once the settings levels above it are taken into account, and every member of `sources` names the level a value comes from. When `false` or left out, `settings` holds what each channel itself stores.
- `max_items` (Number) Maximum number of items to fetch. If unset or 0, all items are fetched.
- `slack_channel_id` (String) Slack's identifier for one channel of that workspace, as in the channel object's `slack.channel_id`. It is not the channel object's `id`. With it `data` holds that channel alone, or nothing when the channel is not set up.

### Read-Only

- `items` (Attributes List) The items returned by the data source (see [below for nested schema](#nestedatt--items))

<a id="nestedatt--items"></a>
### Nested Schema for `items`

Read-Only:

- `created_at` (String) Time the channel was set up, by whichever route. It does not change for as long as `id` does not.
- `id` (String) The channel's identifier. Starts with `slch_`. It does not change for as long as the channel is set up, with one exception: a channel that is not configured can get a new one. A channel that is removed and set up again also has a new one. The old one keeps returning 404; look the channel up by its Slack identifiers for the new one.
- `settings` (Attributes) What the channel itself stores or, with `include_inherited`, what applies in it. `sources` says which. (see [below for nested schema](#nestedatt--items--settings))
- `slack` (Attributes) Slack's own identifiers for the channel. (see [below for nested schema](#nestedatt--items--slack))
- `sources` (Attributes) For each setting, the settings level its value in `settings` comes from. (see [below for nested schema](#nestedatt--items--sources))
- `updated_at` (String) Time Claude Tag's record of the channel last changed. It moves on every change to a setting, and can also move when something no response holds changes, so a later value says to read the channel again, not that a setting changed. Attaching or detaching a Bundle does not by itself move it.

<a id="nestedatt--items--settings"></a>
### Nested Schema for `items.settings`

Read-Only:

- `enabled` (Boolean) Whether Claude is on. The nearest settings level that sets it decides.
- `environment_id` (String) The environment Claude's sessions run in, starting with `env_`, or the identifier of a self-hosted runner pool, starting with `ccpool_`. The nearest settings level that sets it decides.
- `guest_policy` (Attributes) What Claude does in a channel while a Slack guest is in it. The nearest settings level that sets it decides. (see [below for nested schema](#nestedatt--items--settings--guest_policy))
- `instructions` (String) Instructions for Claude. Instructions add up: the text of every settings level that sets it is joined, broadest first.
- `model` (String) The model Claude uses: a model identifier or the name of a model line. The nearest settings level that sets it decides. When none does, Claude uses the product's default model.
- `reply_mode` (Attributes) How Claude takes part in the channel. Only a channel stores one, and no settings level passes one on, so it is always null on a workspace. Null on a channel means the channel stores none yet: Claude then follows the reply mode chosen in Slack, if one was, else `automatic`. A stored reply mode can be changed but never cleared. (see [below for nested schema](#nestedatt--items--settings--reply_mode))

<a id="nestedatt--items--settings--guest_policy"></a>
### Nested Schema for `items.settings.guest_policy`

Read-Only:

- `allow` (Attributes) (see [below for nested schema](#nestedatt--items--settings--guest_policy--allow))
- `channel_only` (Attributes) (see [below for nested schema](#nestedatt--items--settings--guest_policy--channel_only))
- `restrict` (Attributes) (see [below for nested schema](#nestedatt--items--settings--guest_policy--restrict))

<a id="nestedatt--items--settings--guest_policy--allow"></a>
### Nested Schema for `items.settings.guest_policy.allow`


<a id="nestedatt--items--settings--guest_policy--channel_only"></a>
### Nested Schema for `items.settings.guest_policy.channel_only`


<a id="nestedatt--items--settings--guest_policy--restrict"></a>
### Nested Schema for `items.settings.guest_policy.restrict`



<a id="nestedatt--items--settings--reply_mode"></a>
### Nested Schema for `items.settings.reply_mode`

Read-Only:

- `always_awake` (Attributes) (see [below for nested schema](#nestedatt--items--settings--reply_mode--always_awake))
- `automatic` (Attributes) (see [below for nested schema](#nestedatt--items--settings--reply_mode--automatic))
- `mention_only` (Attributes) (see [below for nested schema](#nestedatt--items--settings--reply_mode--mention_only))
- `thread` (Attributes) (see [below for nested schema](#nestedatt--items--settings--reply_mode--thread))

<a id="nestedatt--items--settings--reply_mode--always_awake"></a>
### Nested Schema for `items.settings.reply_mode.always_awake`


<a id="nestedatt--items--settings--reply_mode--automatic"></a>
### Nested Schema for `items.settings.reply_mode.automatic`


<a id="nestedatt--items--settings--reply_mode--mention_only"></a>
### Nested Schema for `items.settings.reply_mode.mention_only`


<a id="nestedatt--items--settings--reply_mode--thread"></a>
### Nested Schema for `items.settings.reply_mode.thread`




<a id="nestedatt--items--slack"></a>
### Nested Schema for `items.slack`

Read-Only:

- `channel_id` (String) Slack's identifier for the channel, starting with `C` or `G`, such as `C0456EFGH`.
- `workspace_id` (String) Slack's identifier for the workspace the channel is in, starting with `T`, such as `T0123ABCD`.


<a id="nestedatt--items--sources"></a>
### Nested Schema for `items.sources`

Read-Only:

- `enabled` (Attributes) The settings level `enabled` comes from. (see [below for nested schema](#nestedatt--items--sources--enabled))
- `environment_id` (Attributes) The settings level `environment_id` comes from. (see [below for nested schema](#nestedatt--items--sources--environment_id))
- `guest_policy` (Attributes) The settings level `guest_policy` comes from. (see [below for nested schema](#nestedatt--items--sources--guest_policy))
- `instructions` (Attributes List) Every settings level that contributes text to `instructions`, broadest first, in the order their text is joined. Empty when none does. (see [below for nested schema](#nestedatt--items--sources--instructions))
- `model` (Attributes) The settings level `model` comes from. (see [below for nested schema](#nestedatt--items--sources--model))
- `reply_mode` (Attributes) The settings level `reply_mode` comes from: the channel when it stores one. With `include_inherited=true` and no stored mode it is `default`. (see [below for nested schema](#nestedatt--items--sources--reply_mode))

<a id="nestedatt--items--sources--enabled"></a>
### Nested Schema for `items.sources.enabled`

Read-Only:

- `default` (Attributes) (see [below for nested schema](#nestedatt--items--sources--enabled--default))
- `slack_channel` (Attributes) (see [below for nested schema](#nestedatt--items--sources--enabled--slack_channel))
- `slack_default` (Attributes) (see [below for nested schema](#nestedatt--items--sources--enabled--slack_default))
- `slack_grid_channel` (Attributes) (see [below for nested schema](#nestedatt--items--sources--enabled--slack_grid_channel))
- `slack_parent_channel` (Attributes) (see [below for nested schema](#nestedatt--items--sources--enabled--slack_parent_channel))
- `slack_workspace` (Attributes) (see [below for nested schema](#nestedatt--items--sources--enabled--slack_workspace))

<a id="nestedatt--items--sources--enabled--default"></a>
### Nested Schema for `items.sources.enabled.default`


<a id="nestedatt--items--sources--enabled--slack_channel"></a>
### Nested Schema for `items.sources.enabled.slack_channel`

Read-Only:

- `slack_channel_id` (String) The channel's identifier, starting with `slch_`.


<a id="nestedatt--items--sources--enabled--slack_default"></a>
### Nested Schema for `items.sources.enabled.slack_default`


<a id="nestedatt--items--sources--enabled--slack_grid_channel"></a>
### Nested Schema for `items.sources.enabled.slack_grid_channel`

Read-Only:

- `slack` (Attributes) Slack's own identifiers for the channel under that other workspace. (see [below for nested schema](#nestedatt--items--sources--enabled--slack_grid_channel--slack))

<a id="nestedatt--items--sources--enabled--slack_grid_channel--slack"></a>
### Nested Schema for `items.sources.enabled.slack_grid_channel.slack`

Read-Only:

- `channel_id` (String) Slack's identifier for the channel, starting with `C` or `G`, such as `C0456EFGH`.
- `workspace_id` (String) Slack's identifier for the workspace the channel is in, starting with `T`, such as `T0123ABCD`.



<a id="nestedatt--items--sources--enabled--slack_parent_channel"></a>
### Nested Schema for `items.sources.enabled.slack_parent_channel`

Read-Only:

- `slack_channel_id` (String) The parent channel's identifier, starting with `slch_`.


<a id="nestedatt--items--sources--enabled--slack_workspace"></a>
### Nested Schema for `items.sources.enabled.slack_workspace`

Read-Only:

- `slack_workspace_id` (String) The workspace's identifier, starting with `slws_`.



<a id="nestedatt--items--sources--environment_id"></a>
### Nested Schema for `items.sources.environment_id`

Read-Only:

- `default` (Attributes) (see [below for nested schema](#nestedatt--items--sources--environment_id--default))
- `slack_channel` (Attributes) (see [below for nested schema](#nestedatt--items--sources--environment_id--slack_channel))
- `slack_default` (Attributes) (see [below for nested schema](#nestedatt--items--sources--environment_id--slack_default))
- `slack_grid_channel` (Attributes) (see [below for nested schema](#nestedatt--items--sources--environment_id--slack_grid_channel))
- `slack_parent_channel` (Attributes) (see [below for nested schema](#nestedatt--items--sources--environment_id--slack_parent_channel))
- `slack_workspace` (Attributes) (see [below for nested schema](#nestedatt--items--sources--environment_id--slack_workspace))

<a id="nestedatt--items--sources--environment_id--default"></a>
### Nested Schema for `items.sources.environment_id.default`


<a id="nestedatt--items--sources--environment_id--slack_channel"></a>
### Nested Schema for `items.sources.environment_id.slack_channel`

Read-Only:

- `slack_channel_id` (String) The channel's identifier, starting with `slch_`.


<a id="nestedatt--items--sources--environment_id--slack_default"></a>
### Nested Schema for `items.sources.environment_id.slack_default`


<a id="nestedatt--items--sources--environment_id--slack_grid_channel"></a>
### Nested Schema for `items.sources.environment_id.slack_grid_channel`

Read-Only:

- `slack` (Attributes) Slack's own identifiers for the channel under that other workspace. (see [below for nested schema](#nestedatt--items--sources--environment_id--slack_grid_channel--slack))

<a id="nestedatt--items--sources--environment_id--slack_grid_channel--slack"></a>
### Nested Schema for `items.sources.environment_id.slack_grid_channel.slack`

Read-Only:

- `channel_id` (String) Slack's identifier for the channel, starting with `C` or `G`, such as `C0456EFGH`.
- `workspace_id` (String) Slack's identifier for the workspace the channel is in, starting with `T`, such as `T0123ABCD`.



<a id="nestedatt--items--sources--environment_id--slack_parent_channel"></a>
### Nested Schema for `items.sources.environment_id.slack_parent_channel`

Read-Only:

- `slack_channel_id` (String) The parent channel's identifier, starting with `slch_`.


<a id="nestedatt--items--sources--environment_id--slack_workspace"></a>
### Nested Schema for `items.sources.environment_id.slack_workspace`

Read-Only:

- `slack_workspace_id` (String) The workspace's identifier, starting with `slws_`.



<a id="nestedatt--items--sources--guest_policy"></a>
### Nested Schema for `items.sources.guest_policy`

Read-Only:

- `default` (Attributes) (see [below for nested schema](#nestedatt--items--sources--guest_policy--default))
- `slack_channel` (Attributes) (see [below for nested schema](#nestedatt--items--sources--guest_policy--slack_channel))
- `slack_default` (Attributes) (see [below for nested schema](#nestedatt--items--sources--guest_policy--slack_default))
- `slack_grid_channel` (Attributes) (see [below for nested schema](#nestedatt--items--sources--guest_policy--slack_grid_channel))
- `slack_parent_channel` (Attributes) (see [below for nested schema](#nestedatt--items--sources--guest_policy--slack_parent_channel))
- `slack_workspace` (Attributes) (see [below for nested schema](#nestedatt--items--sources--guest_policy--slack_workspace))

<a id="nestedatt--items--sources--guest_policy--default"></a>
### Nested Schema for `items.sources.guest_policy.default`


<a id="nestedatt--items--sources--guest_policy--slack_channel"></a>
### Nested Schema for `items.sources.guest_policy.slack_channel`

Read-Only:

- `slack_channel_id` (String) The channel's identifier, starting with `slch_`.


<a id="nestedatt--items--sources--guest_policy--slack_default"></a>
### Nested Schema for `items.sources.guest_policy.slack_default`


<a id="nestedatt--items--sources--guest_policy--slack_grid_channel"></a>
### Nested Schema for `items.sources.guest_policy.slack_grid_channel`

Read-Only:

- `slack` (Attributes) Slack's own identifiers for the channel under that other workspace. (see [below for nested schema](#nestedatt--items--sources--guest_policy--slack_grid_channel--slack))

<a id="nestedatt--items--sources--guest_policy--slack_grid_channel--slack"></a>
### Nested Schema for `items.sources.guest_policy.slack_grid_channel.slack`

Read-Only:

- `channel_id` (String) Slack's identifier for the channel, starting with `C` or `G`, such as `C0456EFGH`.
- `workspace_id` (String) Slack's identifier for the workspace the channel is in, starting with `T`, such as `T0123ABCD`.



<a id="nestedatt--items--sources--guest_policy--slack_parent_channel"></a>
### Nested Schema for `items.sources.guest_policy.slack_parent_channel`

Read-Only:

- `slack_channel_id` (String) The parent channel's identifier, starting with `slch_`.


<a id="nestedatt--items--sources--guest_policy--slack_workspace"></a>
### Nested Schema for `items.sources.guest_policy.slack_workspace`

Read-Only:

- `slack_workspace_id` (String) The workspace's identifier, starting with `slws_`.



<a id="nestedatt--items--sources--instructions"></a>
### Nested Schema for `items.sources.instructions`

Read-Only:

- `default` (Attributes) (see [below for nested schema](#nestedatt--items--sources--instructions--default))
- `slack_channel` (Attributes) (see [below for nested schema](#nestedatt--items--sources--instructions--slack_channel))
- `slack_default` (Attributes) (see [below for nested schema](#nestedatt--items--sources--instructions--slack_default))
- `slack_grid_channel` (Attributes) (see [below for nested schema](#nestedatt--items--sources--instructions--slack_grid_channel))
- `slack_parent_channel` (Attributes) (see [below for nested schema](#nestedatt--items--sources--instructions--slack_parent_channel))
- `slack_workspace` (Attributes) (see [below for nested schema](#nestedatt--items--sources--instructions--slack_workspace))

<a id="nestedatt--items--sources--instructions--default"></a>
### Nested Schema for `items.sources.instructions.default`


<a id="nestedatt--items--sources--instructions--slack_channel"></a>
### Nested Schema for `items.sources.instructions.slack_channel`

Read-Only:

- `slack_channel_id` (String) The channel's identifier, starting with `slch_`.


<a id="nestedatt--items--sources--instructions--slack_default"></a>
### Nested Schema for `items.sources.instructions.slack_default`


<a id="nestedatt--items--sources--instructions--slack_grid_channel"></a>
### Nested Schema for `items.sources.instructions.slack_grid_channel`

Read-Only:

- `slack` (Attributes) Slack's own identifiers for the channel under that other workspace. (see [below for nested schema](#nestedatt--items--sources--instructions--slack_grid_channel--slack))

<a id="nestedatt--items--sources--instructions--slack_grid_channel--slack"></a>
### Nested Schema for `items.sources.instructions.slack_grid_channel.slack`

Read-Only:

- `channel_id` (String) Slack's identifier for the channel, starting with `C` or `G`, such as `C0456EFGH`.
- `workspace_id` (String) Slack's identifier for the workspace the channel is in, starting with `T`, such as `T0123ABCD`.



<a id="nestedatt--items--sources--instructions--slack_parent_channel"></a>
### Nested Schema for `items.sources.instructions.slack_parent_channel`

Read-Only:

- `slack_channel_id` (String) The parent channel's identifier, starting with `slch_`.


<a id="nestedatt--items--sources--instructions--slack_workspace"></a>
### Nested Schema for `items.sources.instructions.slack_workspace`

Read-Only:

- `slack_workspace_id` (String) The workspace's identifier, starting with `slws_`.



<a id="nestedatt--items--sources--model"></a>
### Nested Schema for `items.sources.model`

Read-Only:

- `default` (Attributes) (see [below for nested schema](#nestedatt--items--sources--model--default))
- `slack_channel` (Attributes) (see [below for nested schema](#nestedatt--items--sources--model--slack_channel))
- `slack_default` (Attributes) (see [below for nested schema](#nestedatt--items--sources--model--slack_default))
- `slack_grid_channel` (Attributes) (see [below for nested schema](#nestedatt--items--sources--model--slack_grid_channel))
- `slack_parent_channel` (Attributes) (see [below for nested schema](#nestedatt--items--sources--model--slack_parent_channel))
- `slack_workspace` (Attributes) (see [below for nested schema](#nestedatt--items--sources--model--slack_workspace))

<a id="nestedatt--items--sources--model--default"></a>
### Nested Schema for `items.sources.model.default`


<a id="nestedatt--items--sources--model--slack_channel"></a>
### Nested Schema for `items.sources.model.slack_channel`

Read-Only:

- `slack_channel_id` (String) The channel's identifier, starting with `slch_`.


<a id="nestedatt--items--sources--model--slack_default"></a>
### Nested Schema for `items.sources.model.slack_default`


<a id="nestedatt--items--sources--model--slack_grid_channel"></a>
### Nested Schema for `items.sources.model.slack_grid_channel`

Read-Only:

- `slack` (Attributes) Slack's own identifiers for the channel under that other workspace. (see [below for nested schema](#nestedatt--items--sources--model--slack_grid_channel--slack))

<a id="nestedatt--items--sources--model--slack_grid_channel--slack"></a>
### Nested Schema for `items.sources.model.slack_grid_channel.slack`

Read-Only:

- `channel_id` (String) Slack's identifier for the channel, starting with `C` or `G`, such as `C0456EFGH`.
- `workspace_id` (String) Slack's identifier for the workspace the channel is in, starting with `T`, such as `T0123ABCD`.



<a id="nestedatt--items--sources--model--slack_parent_channel"></a>
### Nested Schema for `items.sources.model.slack_parent_channel`

Read-Only:

- `slack_channel_id` (String) The parent channel's identifier, starting with `slch_`.


<a id="nestedatt--items--sources--model--slack_workspace"></a>
### Nested Schema for `items.sources.model.slack_workspace`

Read-Only:

- `slack_workspace_id` (String) The workspace's identifier, starting with `slws_`.



<a id="nestedatt--items--sources--reply_mode"></a>
### Nested Schema for `items.sources.reply_mode`

Read-Only:

- `default` (Attributes) (see [below for nested schema](#nestedatt--items--sources--reply_mode--default))
- `slack_channel` (Attributes) (see [below for nested schema](#nestedatt--items--sources--reply_mode--slack_channel))
- `slack_default` (Attributes) (see [below for nested schema](#nestedatt--items--sources--reply_mode--slack_default))
- `slack_grid_channel` (Attributes) (see [below for nested schema](#nestedatt--items--sources--reply_mode--slack_grid_channel))
- `slack_parent_channel` (Attributes) (see [below for nested schema](#nestedatt--items--sources--reply_mode--slack_parent_channel))
- `slack_workspace` (Attributes) (see [below for nested schema](#nestedatt--items--sources--reply_mode--slack_workspace))

<a id="nestedatt--items--sources--reply_mode--default"></a>
### Nested Schema for `items.sources.reply_mode.default`


<a id="nestedatt--items--sources--reply_mode--slack_channel"></a>
### Nested Schema for `items.sources.reply_mode.slack_channel`

Read-Only:

- `slack_channel_id` (String) The channel's identifier, starting with `slch_`.


<a id="nestedatt--items--sources--reply_mode--slack_default"></a>
### Nested Schema for `items.sources.reply_mode.slack_default`


<a id="nestedatt--items--sources--reply_mode--slack_grid_channel"></a>
### Nested Schema for `items.sources.reply_mode.slack_grid_channel`

Read-Only:

- `slack` (Attributes) Slack's own identifiers for the channel under that other workspace. (see [below for nested schema](#nestedatt--items--sources--reply_mode--slack_grid_channel--slack))

<a id="nestedatt--items--sources--reply_mode--slack_grid_channel--slack"></a>
### Nested Schema for `items.sources.reply_mode.slack_grid_channel.slack`

Read-Only:

- `channel_id` (String) Slack's identifier for the channel, starting with `C` or `G`, such as `C0456EFGH`.
- `workspace_id` (String) Slack's identifier for the workspace the channel is in, starting with `T`, such as `T0123ABCD`.



<a id="nestedatt--items--sources--reply_mode--slack_parent_channel"></a>
### Nested Schema for `items.sources.reply_mode.slack_parent_channel`

Read-Only:

- `slack_channel_id` (String) The parent channel's identifier, starting with `slch_`.


<a id="nestedatt--items--sources--reply_mode--slack_workspace"></a>
### Nested Schema for `items.sources.reply_mode.slack_workspace`

Read-Only:

- `slack_workspace_id` (String) The workspace's identifier, starting with `slws_`.
