---
# generated by https://github.com/hashicorp/terraform-plugin-docs
page_title: "anthropic_beta_claude_tag_slack_workspace Data Source - Anthropic"
subcategory: ""
description: |-
  A Slack workspace the organization has connected, itself or through its Slack Enterprise Grid, with the settings it stores or, with include_inherited, the settings that apply in it.
---

# anthropic_beta_claude_tag_slack_workspace (Data Source)

A Slack workspace the organization has connected, itself or through its Slack Enterprise Grid, with the settings it stores or, with `include_inherited`, the settings that apply in it.



<!-- schema generated by tfplugindocs -->
## Schema

### Optional

- `betas` (List of String) Values to send in the `anthropic-beta` header, in addition to `experimental-claude-tag-2026-10-21` (always sent) and the provider's `betas`.
- `find_one_by` (Attributes) (see [below for nested schema](#nestedatt--find_one_by))
- `id` (String) The workspace's identifier, starting with `slws_`.
- `include_inherited` (Boolean) When `true`, `settings` holds what applies in the workspace once the organization's Slack defaults are taken into account, and every member of `sources` names the level a value comes from. When `false` or left out, `settings` holds what the workspace itself stores.

### Read-Only

- `created_at` (String) Time the workspace was set up, by whichever route. It does not change for as long as `id` does not.
- `settings` (Attributes) What the workspace itself stores or, with `include_inherited`, what applies in it. `sources` says which. (see [below for nested schema](#nestedatt--settings))
- `slack` (Attributes) Slack's own identifier for the workspace. (see [below for nested schema](#nestedatt--slack))
- `sources` (Attributes) For each setting, the settings level its value in `settings` comes from. (see [below for nested schema](#nestedatt--sources))
- `updated_at` (String) Time Claude Tag's record of the workspace last changed. It moves on every change to a setting, and can also move when something no response holds changes, so a later value says to read the workspace again, not that a setting changed. Attaching or detaching a Bundle does not by itself move it.

<a id="nestedatt--find_one_by"></a>
### Nested Schema for `find_one_by`

Optional:

- `slack_workspace_id` (String) Slack's identifier for one workspace, as in the workspace object's `slack.workspace_id`, not its `id`. With it `data` holds that workspace alone, or nothing when it is not set up.


<a id="nestedatt--settings"></a>
### Nested Schema for `settings`

Read-Only:

- `enabled` (Boolean) Whether Claude is on. The nearest settings level that sets it decides.
- `environment_id` (String) The environment Claude's sessions run in, starting with `env_`, or the identifier of a self-hosted runner pool, starting with `ccpool_`. The nearest settings level that sets it decides.
- `guest_policy` (Attributes) What Claude does in a channel while a Slack guest is in it. The nearest settings level that sets it decides. (see [below for nested schema](#nestedatt--settings--guest_policy))
- `instructions` (String) Instructions for Claude. Instructions add up: the text of every settings level that sets it is joined, broadest first.
- `model` (String) The model Claude uses: a model identifier or the name of a model line. The nearest settings level that sets it decides. When none does, Claude uses the product's default model.
- `reply_mode` (Attributes) How Claude takes part in the channel. Only a channel stores one, and no settings level passes one on, so it is always null on a workspace. Null on a channel means the channel stores none yet: Claude then follows the reply mode chosen in Slack, if one was, else `automatic`. A stored reply mode can be changed but never cleared. (see [below for nested schema](#nestedatt--settings--reply_mode))

<a id="nestedatt--settings--guest_policy"></a>
### Nested Schema for `settings.guest_policy`

Read-Only:

- `allow` (Attributes) (see [below for nested schema](#nestedatt--settings--guest_policy--allow))
- `channel_only` (Attributes) (see [below for nested schema](#nestedatt--settings--guest_policy--channel_only))
- `restrict` (Attributes) (see [below for nested schema](#nestedatt--settings--guest_policy--restrict))

<a id="nestedatt--settings--guest_policy--allow"></a>
### Nested Schema for `settings.guest_policy.allow`


<a id="nestedatt--settings--guest_policy--channel_only"></a>
### Nested Schema for `settings.guest_policy.channel_only`


<a id="nestedatt--settings--guest_policy--restrict"></a>
### Nested Schema for `settings.guest_policy.restrict`



<a id="nestedatt--settings--reply_mode"></a>
### Nested Schema for `settings.reply_mode`

Read-Only:

- `always_awake` (Attributes) (see [below for nested schema](#nestedatt--settings--reply_mode--always_awake))
- `automatic` (Attributes) (see [below for nested schema](#nestedatt--settings--reply_mode--automatic))
- `mention_only` (Attributes) (see [below for nested schema](#nestedatt--settings--reply_mode--mention_only))
- `thread` (Attributes) (see [below for nested schema](#nestedatt--settings--reply_mode--thread))

<a id="nestedatt--settings--reply_mode--always_awake"></a>
### Nested Schema for `settings.reply_mode.always_awake`


<a id="nestedatt--settings--reply_mode--automatic"></a>
### Nested Schema for `settings.reply_mode.automatic`


<a id="nestedatt--settings--reply_mode--mention_only"></a>
### Nested Schema for `settings.reply_mode.mention_only`


<a id="nestedatt--settings--reply_mode--thread"></a>
### Nested Schema for `settings.reply_mode.thread`




<a id="nestedatt--slack"></a>
### Nested Schema for `slack`

Read-Only:

- `workspace_id` (String) Slack's identifier for the workspace, starting with `T`, such as `T0123ABCD`.


<a id="nestedatt--sources"></a>
### Nested Schema for `sources`

Read-Only:

- `enabled` (Attributes) The settings level `enabled` comes from. (see [below for nested schema](#nestedatt--sources--enabled))
- `environment_id` (Attributes) The settings level `environment_id` comes from. (see [below for nested schema](#nestedatt--sources--environment_id))
- `guest_policy` (Attributes) The settings level `guest_policy` comes from. (see [below for nested schema](#nestedatt--sources--guest_policy))
- `instructions` (Attributes List) Every settings level that contributes text to `instructions`, broadest first, in the order their text is joined. Empty when none does. (see [below for nested schema](#nestedatt--sources--instructions))
- `model` (Attributes) The settings level `model` comes from. (see [below for nested schema](#nestedatt--sources--model))
- `reply_mode` (Attributes) The settings level `reply_mode` comes from: the channel when it stores one. With `include_inherited=true` and no stored mode it is `default`. (see [below for nested schema](#nestedatt--sources--reply_mode))

<a id="nestedatt--sources--enabled"></a>
### Nested Schema for `sources.enabled`

Read-Only:

- `default` (Attributes) (see [below for nested schema](#nestedatt--sources--enabled--default))
- `slack_channel` (Attributes) (see [below for nested schema](#nestedatt--sources--enabled--slack_channel))
- `slack_default` (Attributes) (see [below for nested schema](#nestedatt--sources--enabled--slack_default))
- `slack_grid_channel` (Attributes) (see [below for nested schema](#nestedatt--sources--enabled--slack_grid_channel))
- `slack_parent_channel` (Attributes) (see [below for nested schema](#nestedatt--sources--enabled--slack_parent_channel))
- `slack_workspace` (Attributes) (see [below for nested schema](#nestedatt--sources--enabled--slack_workspace))

<a id="nestedatt--sources--enabled--default"></a>
### Nested Schema for `sources.enabled.default`


<a id="nestedatt--sources--enabled--slack_channel"></a>
### Nested Schema for `sources.enabled.slack_channel`

Read-Only:

- `slack_channel_id` (String) The channel's identifier, starting with `slch_`.


<a id="nestedatt--sources--enabled--slack_default"></a>
### Nested Schema for `sources.enabled.slack_default`


<a id="nestedatt--sources--enabled--slack_grid_channel"></a>
### Nested Schema for `sources.enabled.slack_grid_channel`

Read-Only:

- `slack` (Attributes) Slack's own identifiers for the channel under that other workspace. (see [below for nested schema](#nestedatt--sources--enabled--slack_grid_channel--slack))

<a id="nestedatt--sources--enabled--slack_grid_channel--slack"></a>
### Nested Schema for `sources.enabled.slack_grid_channel.slack`

Read-Only:

- `channel_id` (String) Slack's identifier for the channel, starting with `C` or `G`, such as `C0456EFGH`.
- `workspace_id` (String) Slack's identifier for the workspace the channel is in, starting with `T`, such as `T0123ABCD`.



<a id="nestedatt--sources--enabled--slack_parent_channel"></a>
### Nested Schema for `sources.enabled.slack_parent_channel`

Read-Only:

- `slack_channel_id` (String) The parent channel's identifier, starting with `slch_`.


<a id="nestedatt--sources--enabled--slack_workspace"></a>
### Nested Schema for `sources.enabled.slack_workspace`

Read-Only:

- `slack_workspace_id` (String) The workspace's identifier, starting with `slws_`.



<a id="nestedatt--sources--environment_id"></a>
### Nested Schema for `sources.environment_id`

Read-Only:

- `default` (Attributes) (see [below for nested schema](#nestedatt--sources--environment_id--default))
- `slack_channel` (Attributes) (see [below for nested schema](#nestedatt--sources--environment_id--slack_channel))
- `slack_default` (Attributes) (see [below for nested schema](#nestedatt--sources--environment_id--slack_default))
- `slack_grid_channel` (Attributes) (see [below for nested schema](#nestedatt--sources--environment_id--slack_grid_channel))
- `slack_parent_channel` (Attributes) (see [below for nested schema](#nestedatt--sources--environment_id--slack_parent_channel))
- `slack_workspace` (Attributes) (see [below for nested schema](#nestedatt--sources--environment_id--slack_workspace))

<a id="nestedatt--sources--environment_id--default"></a>
### Nested Schema for `sources.environment_id.default`


<a id="nestedatt--sources--environment_id--slack_channel"></a>
### Nested Schema for `sources.environment_id.slack_channel`

Read-Only:

- `slack_channel_id` (String) The channel's identifier, starting with `slch_`.


<a id="nestedatt--sources--environment_id--slack_default"></a>
### Nested Schema for `sources.environment_id.slack_default`


<a id="nestedatt--sources--environment_id--slack_grid_channel"></a>
### Nested Schema for `sources.environment_id.slack_grid_channel`

Read-Only:

- `slack` (Attributes) Slack's own identifiers for the channel under that other workspace. (see [below for nested schema](#nestedatt--sources--environment_id--slack_grid_channel--slack))

<a id="nestedatt--sources--environment_id--slack_grid_channel--slack"></a>
### Nested Schema for `sources.environment_id.slack_grid_channel.slack`

Read-Only:

- `channel_id` (String) Slack's identifier for the channel, starting with `C` or `G`, such as `C0456EFGH`.
- `workspace_id` (String) Slack's identifier for the workspace the channel is in, starting with `T`, such as `T0123ABCD`.



<a id="nestedatt--sources--environment_id--slack_parent_channel"></a>
### Nested Schema for `sources.environment_id.slack_parent_channel`

Read-Only:

- `slack_channel_id` (String) The parent channel's identifier, starting with `slch_`.


<a id="nestedatt--sources--environment_id--slack_workspace"></a>
### Nested Schema for `sources.environment_id.slack_workspace`

Read-Only:

- `slack_workspace_id` (String) The workspace's identifier, starting with `slws_`.



<a id="nestedatt--sources--guest_policy"></a>
### Nested Schema for `sources.guest_policy`

Read-Only:

- `default` (Attributes) (see [below for nested schema](#nestedatt--sources--guest_policy--default))
- `slack_channel` (Attributes) (see [below for nested schema](#nestedatt--sources--guest_policy--slack_channel))
- `slack_default` (Attributes) (see [below for nested schema](#nestedatt--sources--guest_policy--slack_default))
- `slack_grid_channel` (Attributes) (see [below for nested schema](#nestedatt--sources--guest_policy--slack_grid_channel))
- `slack_parent_channel` (Attributes) (see [below for nested schema](#nestedatt--sources--guest_policy--slack_parent_channel))
- `slack_workspace` (Attributes) (see [below for nested schema](#nestedatt--sources--guest_policy--slack_workspace))

<a id="nestedatt--sources--guest_policy--default"></a>
### Nested Schema for `sources.guest_policy.default`


<a id="nestedatt--sources--guest_policy--slack_channel"></a>
### Nested Schema for `sources.guest_policy.slack_channel`

Read-Only:

- `slack_channel_id` (String) The channel's identifier, starting with `slch_`.


<a id="nestedatt--sources--guest_policy--slack_default"></a>
### Nested Schema for `sources.guest_policy.slack_default`


<a id="nestedatt--sources--guest_policy--slack_grid_channel"></a>
### Nested Schema for `sources.guest_policy.slack_grid_channel`

Read-Only:

- `slack` (Attributes) Slack's own identifiers for the channel under that other workspace. (see [below for nested schema](#nestedatt--sources--guest_policy--slack_grid_channel--slack))

<a id="nestedatt--sources--guest_policy--slack_grid_channel--slack"></a>
### Nested Schema for `sources.guest_policy.slack_grid_channel.slack`

Read-Only:

- `channel_id` (String) Slack's identifier for the channel, starting with `C` or `G`, such as `C0456EFGH`.
- `workspace_id` (String) Slack's identifier for the workspace the channel is in, starting with `T`, such as `T0123ABCD`.



<a id="nestedatt--sources--guest_policy--slack_parent_channel"></a>
### Nested Schema for `sources.guest_policy.slack_parent_channel`

Read-Only:

- `slack_channel_id` (String) The parent channel's identifier, starting with `slch_`.


<a id="nestedatt--sources--guest_policy--slack_workspace"></a>
### Nested Schema for `sources.guest_policy.slack_workspace`

Read-Only:

- `slack_workspace_id` (String) The workspace's identifier, starting with `slws_`.



<a id="nestedatt--sources--instructions"></a>
### Nested Schema for `sources.instructions`

Read-Only:

- `default` (Attributes) (see [below for nested schema](#nestedatt--sources--instructions--default))
- `slack_channel` (Attributes) (see [below for nested schema](#nestedatt--sources--instructions--slack_channel))
- `slack_default` (Attributes) (see [below for nested schema](#nestedatt--sources--instructions--slack_default))
- `slack_grid_channel` (Attributes) (see [below for nested schema](#nestedatt--sources--instructions--slack_grid_channel))
- `slack_parent_channel` (Attributes) (see [below for nested schema](#nestedatt--sources--instructions--slack_parent_channel))
- `slack_workspace` (Attributes) (see [below for nested schema](#nestedatt--sources--instructions--slack_workspace))

<a id="nestedatt--sources--instructions--default"></a>
### Nested Schema for `sources.instructions.default`


<a id="nestedatt--sources--instructions--slack_channel"></a>
### Nested Schema for `sources.instructions.slack_channel`

Read-Only:

- `slack_channel_id` (String) The channel's identifier, starting with `slch_`.


<a id="nestedatt--sources--instructions--slack_default"></a>
### Nested Schema for `sources.instructions.slack_default`


<a id="nestedatt--sources--instructions--slack_grid_channel"></a>
### Nested Schema for `sources.instructions.slack_grid_channel`

Read-Only:

- `slack` (Attributes) Slack's own identifiers for the channel under that other workspace. (see [below for nested schema](#nestedatt--sources--instructions--slack_grid_channel--slack))

<a id="nestedatt--sources--instructions--slack_grid_channel--slack"></a>
### Nested Schema for `sources.instructions.slack_grid_channel.slack`

Read-Only:

- `channel_id` (String) Slack's identifier for the channel, starting with `C` or `G`, such as `C0456EFGH`.
- `workspace_id` (String) Slack's identifier for the workspace the channel is in, starting with `T`, such as `T0123ABCD`.



<a id="nestedatt--sources--instructions--slack_parent_channel"></a>
### Nested Schema for `sources.instructions.slack_parent_channel`

Read-Only:

- `slack_channel_id` (String) The parent channel's identifier, starting with `slch_`.


<a id="nestedatt--sources--instructions--slack_workspace"></a>
### Nested Schema for `sources.instructions.slack_workspace`

Read-Only:

- `slack_workspace_id` (String) The workspace's identifier, starting with `slws_`.



<a id="nestedatt--sources--model"></a>
### Nested Schema for `sources.model`

Read-Only:

- `default` (Attributes) (see [below for nested schema](#nestedatt--sources--model--default))
- `slack_channel` (Attributes) (see [below for nested schema](#nestedatt--sources--model--slack_channel))
- `slack_default` (Attributes) (see [below for nested schema](#nestedatt--sources--model--slack_default))
- `slack_grid_channel` (Attributes) (see [below for nested schema](#nestedatt--sources--model--slack_grid_channel))
- `slack_parent_channel` (Attributes) (see [below for nested schema](#nestedatt--sources--model--slack_parent_channel))
- `slack_workspace` (Attributes) (see [below for nested schema](#nestedatt--sources--model--slack_workspace))

<a id="nestedatt--sources--model--default"></a>
### Nested Schema for `sources.model.default`


<a id="nestedatt--sources--model--slack_channel"></a>
### Nested Schema for `sources.model.slack_channel`

Read-Only:

- `slack_channel_id` (String) The channel's identifier, starting with `slch_`.


<a id="nestedatt--sources--model--slack_default"></a>
### Nested Schema for `sources.model.slack_default`


<a id="nestedatt--sources--model--slack_grid_channel"></a>
### Nested Schema for `sources.model.slack_grid_channel`

Read-Only:

- `slack` (Attributes) Slack's own identifiers for the channel under that other workspace. (see [below for nested schema](#nestedatt--sources--model--slack_grid_channel--slack))

<a id="nestedatt--sources--model--slack_grid_channel--slack"></a>
### Nested Schema for `sources.model.slack_grid_channel.slack`

Read-Only:

- `channel_id` (String) Slack's identifier for the channel, starting with `C` or `G`, such as `C0456EFGH`.
- `workspace_id` (String) Slack's identifier for the workspace the channel is in, starting with `T`, such as `T0123ABCD`.



<a id="nestedatt--sources--model--slack_parent_channel"></a>
### Nested Schema for `sources.model.slack_parent_channel`

Read-Only:

- `slack_channel_id` (String) The parent channel's identifier, starting with `slch_`.


<a id="nestedatt--sources--model--slack_workspace"></a>
### Nested Schema for `sources.model.slack_workspace`

Read-Only:

- `slack_workspace_id` (String) The workspace's identifier, starting with `slws_`.



<a id="nestedatt--sources--reply_mode"></a>
### Nested Schema for `sources.reply_mode`

Read-Only:

- `default` (Attributes) (see [below for nested schema](#nestedatt--sources--reply_mode--default))
- `slack_channel` (Attributes) (see [below for nested schema](#nestedatt--sources--reply_mode--slack_channel))
- `slack_default` (Attributes) (see [below for nested schema](#nestedatt--sources--reply_mode--slack_default))
- `slack_grid_channel` (Attributes) (see [below for nested schema](#nestedatt--sources--reply_mode--slack_grid_channel))
- `slack_parent_channel` (Attributes) (see [below for nested schema](#nestedatt--sources--reply_mode--slack_parent_channel))
- `slack_workspace` (Attributes) (see [below for nested schema](#nestedatt--sources--reply_mode--slack_workspace))

<a id="nestedatt--sources--reply_mode--default"></a>
### Nested Schema for `sources.reply_mode.default`


<a id="nestedatt--sources--reply_mode--slack_channel"></a>
### Nested Schema for `sources.reply_mode.slack_channel`

Read-Only:

- `slack_channel_id` (String) The channel's identifier, starting with `slch_`.


<a id="nestedatt--sources--reply_mode--slack_default"></a>
### Nested Schema for `sources.reply_mode.slack_default`


<a id="nestedatt--sources--reply_mode--slack_grid_channel"></a>
### Nested Schema for `sources.reply_mode.slack_grid_channel`

Read-Only:

- `slack` (Attributes) Slack's own identifiers for the channel under that other workspace. (see [below for nested schema](#nestedatt--sources--reply_mode--slack_grid_channel--slack))

<a id="nestedatt--sources--reply_mode--slack_grid_channel--slack"></a>
### Nested Schema for `sources.reply_mode.slack_grid_channel.slack`

Read-Only:

- `channel_id` (String) Slack's identifier for the channel, starting with `C` or `G`, such as `C0456EFGH`.
- `workspace_id` (String) Slack's identifier for the workspace the channel is in, starting with `T`, such as `T0123ABCD`.



<a id="nestedatt--sources--reply_mode--slack_parent_channel"></a>
### Nested Schema for `sources.reply_mode.slack_parent_channel`

Read-Only:

- `slack_channel_id` (String) The parent channel's identifier, starting with `slch_`.


<a id="nestedatt--sources--reply_mode--slack_workspace"></a>
### Nested Schema for `sources.reply_mode.slack_workspace`

Read-Only:

- `slack_workspace_id` (String) The workspace's identifier, starting with `slws_`.
