---
# generated by https://github.com/hashicorp/terraform-plugin-docs
page_title: "anthropic_beta_claude_tag_slack_workspaces Data Source - Anthropic"
subcategory: ""
description: |-
  
---

# anthropic_beta_claude_tag_slack_workspaces (Data Source)





<!-- schema generated by tfplugindocs -->
## Schema

### Optional

- `betas` (List of String) Values to send in the `anthropic-beta` header, in addition to `experimental-claude-tag-2026-10-21` (always sent) and the provider's `betas`.
- `include_inherited` (Boolean) When `true`, `settings` holds what applies in each workspace once the organization's Slack defaults are taken into account, and every member of `sources` names the level a value comes from. When `false` or left out, `settings` holds what each workspace itself stores.
- `max_items` (Number) Maximum number of items to fetch. If unset or 0, all items are fetched.
- `slack_workspace_id` (String) Slack's identifier for one workspace, as in the workspace object's `slack.workspace_id`, not its `id`. With it `data` holds that workspace alone, or nothing when it is not set up.

### Read-Only

- `items` (Attributes List) The items returned by the data source (see [below for nested schema](#nestedatt--items))

<a id="nestedatt--items"></a>
### Nested Schema for `items`

Read-Only:

- `created_at` (String) Time the workspace was set up, by whichever route. It does not change for as long as `id` does not.
- `id` (String) The workspace's identifier. Starts with `slws_`. It does not change for as long as the workspace is set up. A workspace that is removed and set up again has a new one, and the old one keeps returning 404; look the workspace up by its Slack identifier for the new one.
- `settings` (Attributes) What the workspace itself stores or, with `include_inherited`, what applies in it. `sources` says which. (see [below for nested schema](#nestedatt--items--settings))
- `slack` (Attributes) Slack's own identifier for the workspace. (see [below for nested schema](#nestedatt--items--slack))
- `sources` (Attributes) For each setting, the settings level its value in `settings` comes from. (see [below for nested schema](#nestedatt--items--sources))
- `updated_at` (String) Time Claude Tag's record of the workspace last changed. It moves on every change to a setting, and can also move when something no response holds changes, so a later value says to read the workspace again, not that a setting changed. Attaching or detaching a Bundle does not by itself move it.

<a id="nestedatt--items--settings"></a>
### Nested Schema for `items.settings`

Read-Only:

- `enabled` (Boolean) Whether Claude is on. The nearest settings level that sets it decides.
- `environment_id` (String) The environment Claude's sessions run in, starting with `env_`, or the identifier of a self-hosted runner pool, starting with `ccpool_`. The nearest settings level that sets it decides.
- `guest_policy` (Attributes) What Claude does in a channel while a Slack guest is in it. The nearest settings level that sets it decides. (see [below for nested schema](#nestedatt--items--settings--guest_policy))
- `instructions` (String) Instructions for Claude. Instructions add up: the text of every settings level that sets it is joined, broadest first.
- `model` (String) The model Claude uses: a model identifier or the name of a model line. The nearest settings level that sets it decides. When none does, Claude uses the product's default model.
- `reply_mode` (Attributes) How Claude takes part in the channel. Only a channel stores one, and no settings level passes one on, so it is always null on a workspace. Null on a channel means the channel stores none yet: Claude then follows the reply mode chosen in Slack, if one was, else `automatic`. A stored reply mode can be changed but never cleared. (see [below for nested schema](#nestedatt--items--settings--reply_mode))

<a id="nestedatt--items--settings--guest_policy"></a>
### Nested Schema for `items.settings.guest_policy`

Read-Only:

- `allow` (Attributes) (see [below for nested schema](#nestedatt--items--settings--guest_policy--allow))
- `channel_only` (Attributes) (see [below for nested schema](#nestedatt--items--settings--guest_policy--channel_only))
- `restrict` (Attributes) (see [below for nested schema](#nestedatt--items--settings--guest_policy--restrict))

<a id="nestedatt--items--settings--guest_policy--allow"></a>
### Nested Schema for `items.settings.guest_policy.allow`


<a id="nestedatt--items--settings--guest_policy--channel_only"></a>
### Nested Schema for `items.settings.guest_policy.channel_only`


<a id="nestedatt--items--settings--guest_policy--restrict"></a>
### Nested Schema for `items.settings.guest_policy.restrict`



<a id="nestedatt--items--settings--reply_mode"></a>
### Nested Schema for `items.settings.reply_mode`

Read-Only:

- `always_awake` (Attributes) (see [below for nested schema](#nestedatt--items--settings--reply_mode--always_awake))
- `automatic` (Attributes) (see [below for nested schema](#nestedatt--items--settings--reply_mode--automatic))
- `mention_only` (Attributes) (see [below for nested schema](#nestedatt--items--settings--reply_mode--mention_only))
- `thread` (Attributes) (see [below for nested schema](#nestedatt--items--settings--reply_mode--thread))

<a id="nestedatt--items--settings--reply_mode--always_awake"></a>
### Nested Schema for `items.settings.reply_mode.always_awake`


<a id="nestedatt--items--settings--reply_mode--automatic"></a>
### Nested Schema for `items.settings.reply_mode.automatic`


<a id="nestedatt--items--settings--reply_mode--mention_only"></a>
### Nested Schema for `items.settings.reply_mode.mention_only`


<a id="nestedatt--items--settings--reply_mode--thread"></a>
### Nested Schema for `items.settings.reply_mode.thread`




<a id="nestedatt--items--slack"></a>
### Nested Schema for `items.slack`

Read-Only:

- `workspace_id` (String) Slack's identifier for the workspace, starting with `T`, such as `T0123ABCD`.


<a id="nestedatt--items--sources"></a>
### Nested Schema for `items.sources`

Read-Only:

- `enabled` (Attributes) The settings level `enabled` comes from. (see [below for nested schema](#nestedatt--items--sources--enabled))
- `environment_id` (Attributes) The settings level `environment_id` comes from. (see [below for nested schema](#nestedatt--items--sources--environment_id))
- `guest_policy` (Attributes) The settings level `guest_policy` comes from. (see [below for nested schema](#nestedatt--items--sources--guest_policy))
- `instructions` (Attributes List) Every settings level that contributes text to `instructions`, broadest first, in the order their text is joined. Empty when none does. (see [below for nested schema](#nestedatt--items--sources--instructions))
- `model` (Attributes) The settings level `model` comes from. (see [below for nested schema](#nestedatt--items--sources--model))
- `reply_mode` (Attributes) The settings level `reply_mode` comes from: the channel when it stores one. With `include_inherited=true` and no stored mode it is `default`. (see [below for nested schema](#nestedatt--items--sources--reply_mode))

<a id="nestedatt--items--sources--enabled"></a>
### Nested Schema for `items.sources.enabled`

Read-Only:

- `default` (Attributes) (see [below for nested schema](#nestedatt--items--sources--enabled--default))
- `slack_channel` (Attributes) (see [below for nested schema](#nestedatt--items--sources--enabled--slack_channel))
- `slack_default` (Attributes) (see [below for nested schema](#nestedatt--items--sources--enabled--slack_default))
- `slack_grid_channel` (Attributes) (see [below for nested schema](#nestedatt--items--sources--enabled--slack_grid_channel))
- `slack_parent_channel` (Attributes) (see [below for nested schema](#nestedatt--items--sources--enabled--slack_parent_channel))
- `slack_workspace` (Attributes) (see [below for nested schema](#nestedatt--items--sources--enabled--slack_workspace))

<a id="nestedatt--items--sources--enabled--default"></a>
### Nested Schema for `items.sources.enabled.default`


<a id="nestedatt--items--sources--enabled--slack_channel"></a>
### Nested Schema for `items.sources.enabled.slack_channel`

Read-Only:

- `slack_channel_id` (String) The channel's identifier, starting with `slch_`.


<a id="nestedatt--items--sources--enabled--slack_default"></a>
### Nested Schema for `items.sources.enabled.slack_default`


<a id="nestedatt--items--sources--enabled--slack_grid_channel"></a>
### Nested Schema for `items.sources.enabled.slack_grid_channel`

Read-Only:

- `slack` (Attributes) Slack's own identifiers for the channel under that other workspace. (see [below for nested schema](#nestedatt--items--sources--enabled--slack_grid_channel--slack))

<a id="nestedatt--items--sources--enabled--slack_grid_channel--slack"></a>
### Nested Schema for `items.sources.enabled.slack_grid_channel.slack`

Read-Only:

- `channel_id` (String) Slack's identifier for the channel, starting with `C` or `G`, such as `C0456EFGH`.
- `workspace_id` (String) Slack's identifier for the workspace the channel is in, starting with `T`, such as `T0123ABCD`.



<a id="nestedatt--items--sources--enabled--slack_parent_channel"></a>
### Nested Schema for `items.sources.enabled.slack_parent_channel`

Read-Only:

- `slack_channel_id` (String) The parent channel's identifier, starting with `slch_`.


<a id="nestedatt--items--sources--enabled--slack_workspace"></a>
### Nested Schema for `items.sources.enabled.slack_workspace`

Read-Only:

- `slack_workspace_id` (String) The workspace's identifier, starting with `slws_`.



<a id="nestedatt--items--sources--environment_id"></a>
### Nested Schema for `items.sources.environment_id`

Read-Only:

- `default` (Attributes) (see [below for nested schema](#nestedatt--items--sources--environment_id--default))
- `slack_channel` (Attributes) (see [below for nested schema](#nestedatt--items--sources--environment_id--slack_channel))
- `slack_default` (Attributes) (see [below for nested schema](#nestedatt--items--sources--environment_id--slack_default))
- `slack_grid_channel` (Attributes) (see [below for nested schema](#nestedatt--items--sources--environment_id--slack_grid_channel))
- `slack_parent_channel` (Attributes) (see [below for nested schema](#nestedatt--items--sources--environment_id--slack_parent_channel))
- `slack_workspace` (Attributes) (see [below for nested schema](#nestedatt--items--sources--environment_id--slack_workspace))

<a id="nestedatt--items--sources--environment_id--default"></a>
### Nested Schema for `items.sources.environment_id.default`


<a id="nestedatt--items--sources--environment_id--slack_channel"></a>
### Nested Schema for `items.sources.environment_id.slack_channel`

Read-Only:

- `slack_channel_id` (String) The channel's identifier, starting with `slch_`.


<a id="nestedatt--items--sources--environment_id--slack_default"></a>
### Nested Schema for `items.sources.environment_id.slack_default`


<a id="nestedatt--items--sources--environment_id--slack_grid_channel"></a>
### Nested Schema for `items.sources.environment_id.slack_grid_channel`

Read-Only:

- `slack` (Attributes) Slack's own identifiers for the channel under that other workspace. (see [below for nested schema](#nestedatt--items--sources--environment_id--slack_grid_channel--slack))

<a id="nestedatt--items--sources--environment_id--slack_grid_channel--slack"></a>
### Nested Schema for `items.sources.environment_id.slack_grid_channel.slack`

Read-Only:

- `channel_id` (String) Slack's identifier for the channel, starting with `C` or `G`, such as `C0456EFGH`.
- `workspace_id` (String) Slack's identifier for the workspace the channel is in, starting with `T`, such as `T0123ABCD`.



<a id="nestedatt--items--sources--environment_id--slack_parent_channel"></a>
### Nested Schema for `items.sources.environment_id.slack_parent_channel`

Read-Only:

- `slack_channel_id` (String) The parent channel's identifier, starting with `slch_`.


<a id="nestedatt--items--sources--environment_id--slack_workspace"></a>
### Nested Schema for `items.sources.environment_id.slack_workspace`

Read-Only:

- `slack_workspace_id` (String) The workspace's identifier, starting with `slws_`.



<a id="nestedatt--items--sources--guest_policy"></a>
### Nested Schema for `items.sources.guest_policy`

Read-Only:

- `default` (Attributes) (see [below for nested schema](#nestedatt--items--sources--guest_policy--default))
- `slack_channel` (Attributes) (see [below for nested schema](#nestedatt--items--sources--guest_policy--slack_channel))
- `slack_default` (Attributes) (see [below for nested schema](#nestedatt--items--sources--guest_policy--slack_default))
- `slack_grid_channel` (Attributes) (see [below for nested schema](#nestedatt--items--sources--guest_policy--slack_grid_channel))
- `slack_parent_channel` (Attributes) (see [below for nested schema](#nestedatt--items--sources--guest_policy--slack_parent_channel))
- `slack_workspace` (Attributes) (see [below for nested schema](#nestedatt--items--sources--guest_policy--slack_workspace))

<a id="nestedatt--items--sources--guest_policy--default"></a>
### Nested Schema for `items.sources.guest_policy.default`


<a id="nestedatt--items--sources--guest_policy--slack_channel"></a>
### Nested Schema for `items.sources.guest_policy.slack_channel`

Read-Only:

- `slack_channel_id` (String) The channel's identifier, starting with `slch_`.


<a id="nestedatt--items--sources--guest_policy--slack_default"></a>
### Nested Schema for `items.sources.guest_policy.slack_default`


<a id="nestedatt--items--sources--guest_policy--slack_grid_channel"></a>
### Nested Schema for `items.sources.guest_policy.slack_grid_channel`

Read-Only:

- `slack` (Attributes) Slack's own identifiers for the channel under that other workspace. (see [below for nested schema](#nestedatt--items--sources--guest_policy--slack_grid_channel--slack))

<a id="nestedatt--items--sources--guest_policy--slack_grid_channel--slack"></a>
### Nested Schema for `items.sources.guest_policy.slack_grid_channel.slack`

Read-Only:

- `channel_id` (String) Slack's identifier for the channel, starting with `C` or `G`, such as `C0456EFGH`.
- `workspace_id` (String) Slack's identifier for the workspace the channel is in, starting with `T`, such as `T0123ABCD`.



<a id="nestedatt--items--sources--guest_policy--slack_parent_channel"></a>
### Nested Schema for `items.sources.guest_policy.slack_parent_channel`

Read-Only:

- `slack_channel_id` (String) The parent channel's identifier, starting with `slch_`.


<a id="nestedatt--items--sources--guest_policy--slack_workspace"></a>
### Nested Schema for `items.sources.guest_policy.slack_workspace`

Read-Only:

- `slack_workspace_id` (String) The workspace's identifier, starting with `slws_`.



<a id="nestedatt--items--sources--instructions"></a>
### Nested Schema for `items.sources.instructions`

Read-Only:

- `default` (Attributes) (see [below for nested schema](#nestedatt--items--sources--instructions--default))
- `slack_channel` (Attributes) (see [below for nested schema](#nestedatt--items--sources--instructions--slack_channel))
- `slack_default` (Attributes) (see [below for nested schema](#nestedatt--items--sources--instructions--slack_default))
- `slack_grid_channel` (Attributes) (see [below for nested schema](#nestedatt--items--sources--instructions--slack_grid_channel))
- `slack_parent_channel` (Attributes) (see [below for nested schema](#nestedatt--items--sources--instructions--slack_parent_channel))
- `slack_workspace` (Attributes) (see [below for nested schema](#nestedatt--items--sources--instructions--slack_workspace))

<a id="nestedatt--items--sources--instructions--default"></a>
### Nested Schema for `items.sources.instructions.default`


<a id="nestedatt--items--sources--instructions--slack_channel"></a>
### Nested Schema for `items.sources.instructions.slack_channel`

Read-Only:

- `slack_channel_id` (String) The channel's identifier, starting with `slch_`.


<a id="nestedatt--items--sources--instructions--slack_default"></a>
### Nested Schema for `items.sources.instructions.slack_default`


<a id="nestedatt--items--sources--instructions--slack_grid_channel"></a>
### Nested Schema for `items.sources.instructions.slack_grid_channel`

Read-Only:

- `slack` (Attributes) Slack's own identifiers for the channel under that other workspace. (see [below for nested schema](#nestedatt--items--sources--instructions--slack_grid_channel--slack))

<a id="nestedatt--items--sources--instructions--slack_grid_channel--slack"></a>
### Nested Schema for `items.sources.instructions.slack_grid_channel.slack`

Read-Only:

- `channel_id` (String) Slack's identifier for the channel, starting with `C` or `G`, such as `C0456EFGH`.
- `workspace_id` (String) Slack's identifier for the workspace the channel is in, starting with `T`, such as `T0123ABCD`.



<a id="nestedatt--items--sources--instructions--slack_parent_channel"></a>
### Nested Schema for `items.sources.instructions.slack_parent_channel`

Read-Only:

- `slack_channel_id` (String) The parent channel's identifier, starting with `slch_`.


<a id="nestedatt--items--sources--instructions--slack_workspace"></a>
### Nested Schema for `items.sources.instructions.slack_workspace`

Read-Only:

- `slack_workspace_id` (String) The workspace's identifier, starting with `slws_`.



<a id="nestedatt--items--sources--model"></a>
### Nested Schema for `items.sources.model`

Read-Only:

- `default` (Attributes) (see [below for nested schema](#nestedatt--items--sources--model--default))
- `slack_channel` (Attributes) (see [below for nested schema](#nestedatt--items--sources--model--slack_channel))
- `slack_default` (Attributes) (see [below for nested schema](#nestedatt--items--sources--model--slack_default))
- `slack_grid_channel` (Attributes) (see [below for nested schema](#nestedatt--items--sources--model--slack_grid_channel))
- `slack_parent_channel` (Attributes) (see [below for nested schema](#nestedatt--items--sources--model--slack_parent_channel))
- `slack_workspace` (Attributes) (see [below for nested schema](#nestedatt--items--sources--model--slack_workspace))

<a id="nestedatt--items--sources--model--default"></a>
### Nested Schema for `items.sources.model.default`


<a id="nestedatt--items--sources--model--slack_channel"></a>
### Nested Schema for `items.sources.model.slack_channel`

Read-Only:

- `slack_channel_id` (String) The channel's identifier, starting with `slch_`.


<a id="nestedatt--items--sources--model--slack_default"></a>
### Nested Schema for `items.sources.model.slack_default`


<a id="nestedatt--items--sources--model--slack_grid_channel"></a>
### Nested Schema for `items.sources.model.slack_grid_channel`

Read-Only:

- `slack` (Attributes) Slack's own identifiers for the channel under that other workspace. (see [below for nested schema](#nestedatt--items--sources--model--slack_grid_channel--slack))

<a id="nestedatt--items--sources--model--slack_grid_channel--slack"></a>
### Nested Schema for `items.sources.model.slack_grid_channel.slack`

Read-Only:

- `channel_id` (String) Slack's identifier for the channel, starting with `C` or `G`, such as `C0456EFGH`.
- `workspace_id` (String) Slack's identifier for the workspace the channel is in, starting with `T`, such as `T0123ABCD`.



<a id="nestedatt--items--sources--model--slack_parent_channel"></a>
### Nested Schema for `items.sources.model.slack_parent_channel`

Read-Only:

- `slack_channel_id` (String) The parent channel's identifier, starting with `slch_`.


<a id="nestedatt--items--sources--model--slack_workspace"></a>
### Nested Schema for `items.sources.model.slack_workspace`

Read-Only:

- `slack_workspace_id` (String) The workspace's identifier, starting with `slws_`.



<a id="nestedatt--items--sources--reply_mode"></a>
### Nested Schema for `items.sources.reply_mode`

Read-Only:

- `default` (Attributes) (see [below for nested schema](#nestedatt--items--sources--reply_mode--default))
- `slack_channel` (Attributes) (see [below for nested schema](#nestedatt--items--sources--reply_mode--slack_channel))
- `slack_default` (Attributes) (see [below for nested schema](#nestedatt--items--sources--reply_mode--slack_default))
- `slack_grid_channel` (Attributes) (see [below for nested schema](#nestedatt--items--sources--reply_mode--slack_grid_channel))
- `slack_parent_channel` (Attributes) (see [below for nested schema](#nestedatt--items--sources--reply_mode--slack_parent_channel))
- `slack_workspace` (Attributes) (see [below for nested schema](#nestedatt--items--sources--reply_mode--slack_workspace))

<a id="nestedatt--items--sources--reply_mode--default"></a>
### Nested Schema for `items.sources.reply_mode.default`


<a id="nestedatt--items--sources--reply_mode--slack_channel"></a>
### Nested Schema for `items.sources.reply_mode.slack_channel`

Read-Only:

- `slack_channel_id` (String) The channel's identifier, starting with `slch_`.


<a id="nestedatt--items--sources--reply_mode--slack_default"></a>
### Nested Schema for `items.sources.reply_mode.slack_default`


<a id="nestedatt--items--sources--reply_mode--slack_grid_channel"></a>
### Nested Schema for `items.sources.reply_mode.slack_grid_channel`

Read-Only:

- `slack` (Attributes) Slack's own identifiers for the channel under that other workspace. (see [below for nested schema](#nestedatt--items--sources--reply_mode--slack_grid_channel--slack))

<a id="nestedatt--items--sources--reply_mode--slack_grid_channel--slack"></a>
### Nested Schema for `items.sources.reply_mode.slack_grid_channel.slack`

Read-Only:

- `channel_id` (String) Slack's identifier for the channel, starting with `C` or `G`, such as `C0456EFGH`.
- `workspace_id` (String) Slack's identifier for the workspace the channel is in, starting with `T`, such as `T0123ABCD`.



<a id="nestedatt--items--sources--reply_mode--slack_parent_channel"></a>
### Nested Schema for `items.sources.reply_mode.slack_parent_channel`

Read-Only:

- `slack_channel_id` (String) The parent channel's identifier, starting with `slch_`.


<a id="nestedatt--items--sources--reply_mode--slack_workspace"></a>
### Nested Schema for `items.sources.reply_mode.slack_workspace`

Read-Only:

- `slack_workspace_id` (String) The workspace's identifier, starting with `slws_`.
