---
# generated by https://github.com/hashicorp/terraform-plugin-docs
page_title: "anthropic_beta_deployment Data Source - Anthropic"
subcategory: ""
description: |-
  A deployment is a configured instance of an agent — it binds the agent to everything needed to run it autonomously: an environment, credentials, initial events, and an optional schedule.
---

# anthropic_beta_deployment (Data Source)

A deployment is a configured instance of an agent — it binds the agent to everything needed to run it autonomously: an environment, credentials, initial events, and an optional schedule.



<!-- schema generated by tfplugindocs -->
## Schema

### Optional

- `betas` (List of String) Values to send in the `anthropic-beta` header, in addition to `managed-agents-2026-04-01` (always sent) and the provider's `betas`.
- `deployment_id` (String) Unique identifier of the deployment.
- `find_one_by` (Attributes) (see [below for nested schema](#nestedatt--find_one_by))

### Read-Only

- `agent` (Attributes) Reference to the agent this deployment runs, resolved to a concrete version. (see [below for nested schema](#nestedatt--agent))
- `archived_at` (String) Time the deployment was archived. Null if not archived.
- `async_tools` (Attributes) Whether the agent can keep working and respond to messages while its tool calls run. Applies to each session created from this deployment. (see [below for nested schema](#nestedatt--async_tools))
- `budget` (Attributes) Spend ceiling stamped onto each session created from this deployment. Absent when no budget is set. (see [below for nested schema](#nestedatt--budget))
- `created_at` (String) Time the deployment was created.
- `description` (String) Description of what the deployment does.
- `environment_id` (String) ID of the `environment` where sessions run.
- `id` (String) Unique identifier of the deployment.
- `initial_events` (Attributes List) Events sent to each session immediately after creation. (see [below for nested schema](#nestedatt--initial_events))
- `metadata` (Map of String) Arbitrary key-value metadata. Maximum 16 pairs.
- `name` (String) Human-readable name.
- `paused_reason` (Attributes) Why the deployment is `paused`. Non-null exactly when `status` is `paused`; null otherwise. (see [below for nested schema](#nestedatt--paused_reason))
- `resources` (Attributes List) Resources attached to sessions created from this deployment. Echoes the input minus write-only credentials. (see [below for nested schema](#nestedatt--resources))
- `schedule` (Attributes) Recurring cron schedule. Presence enables scheduled execution; null means manual-only. Includes computed timestamps (next fire times, last run) on the cron variant. (see [below for nested schema](#nestedatt--schedule))
- `status` (String) Computed status of the deployment: `active` or `paused`. Archived deployments report `active` with `archived_at` set.
Available values: "active", "paused".
- `updated_at` (String) Time the deployment was last updated.
- `vault_ids` (List of String) Vault IDs supplying stored credentials for sessions created from this deployment.

<a id="nestedatt--find_one_by"></a>
### Nested Schema for `find_one_by`

Optional:

- `agent_id` (String) Filter by agent ID.
- `created_at_gte` (String) Return deployments created at or after this time (inclusive).
- `created_at_lte` (String) Return deployments created at or before this time (inclusive).
- `include_archived` (Boolean) When true, includes archived deployments. Default: false (exclude archived).
- `status` (String) Filter by status: `active` or `paused`. Omit for both. To include archived deployments, use `include_archived` instead; the two cannot be combined.
Available values: "active", "paused".


<a id="nestedatt--agent"></a>
### Nested Schema for `agent`

Read-Only:

- `id` (String)
- `version` (Number)


<a id="nestedatt--async_tools"></a>
### Nested Schema for `async_tools`

Read-Only:

- `disabled` (Attributes) (see [below for nested schema](#nestedatt--async_tools--disabled))
- `enabled` (Attributes) (see [below for nested schema](#nestedatt--async_tools--enabled))

<a id="nestedatt--async_tools--disabled"></a>
### Nested Schema for `async_tools.disabled`


<a id="nestedatt--async_tools--enabled"></a>
### Nested Schema for `async_tools.enabled`



<a id="nestedatt--budget"></a>
### Nested Schema for `budget`

Read-Only:

- `limit` (Attributes) (see [below for nested schema](#nestedatt--budget--limit))

<a id="nestedatt--budget--limit"></a>
### Nested Schema for `budget.limit`

Read-Only:

- `max_list_cost` (Attributes) Maximum list cost the session may accrue. List price is used regardless of any negotiated discount, so the cap fires at or before the actual charge. (see [below for nested schema](#nestedatt--budget--limit--max_list_cost))

<a id="nestedatt--budget--limit--max_list_cost"></a>
### Nested Schema for `budget.limit.max_list_cost`

Read-Only:

- `amount` (String) Amount in minor units of the currency, as an integer decimal string with no leading zeros: "2500" is $25.00 and "50" is fifty cents. A string rather than a number so no float rounding is ever applied.
- `currency` (String) Uppercase ISO-4217 currency code. `USD` is the only currency currently supported; the accepted set is closed and grows only when a new currency is priced.
Available values: "USD".




<a id="nestedatt--initial_events"></a>
### Nested Schema for `initial_events`

Read-Only:

- `system_message` (Attributes) (see [below for nested schema](#nestedatt--initial_events--system_message))
- `user_define_outcome` (Attributes) (see [below for nested schema](#nestedatt--initial_events--user_define_outcome))
- `user_message` (Attributes) (see [below for nested schema](#nestedatt--initial_events--user_message))

<a id="nestedatt--initial_events--system_message"></a>
### Nested Schema for `initial_events.system_message`

Read-Only:

- `content` (Attributes List) System content blocks to append. Text-only. (see [below for nested schema](#nestedatt--initial_events--system_message--content))

<a id="nestedatt--initial_events--system_message--content"></a>
### Nested Schema for `initial_events.system_message.content`

Read-Only:

- `text` (Attributes) (see [below for nested schema](#nestedatt--initial_events--system_message--content--text))

<a id="nestedatt--initial_events--system_message--content--text"></a>
### Nested Schema for `initial_events.system_message.content.text`

Read-Only:

- `text` (String) The text content.




<a id="nestedatt--initial_events--user_define_outcome"></a>
### Nested Schema for `initial_events.user_define_outcome`

Read-Only:

- `description` (String) What the agent should produce. This is the task specification.
- `max_iterations` (Number) Eval→revision cycles before giving up. Default 3, max 20.
- `rubric` (Attributes) How to grade the outcome. Text or file reference. (see [below for nested schema](#nestedatt--initial_events--user_define_outcome--rubric))

<a id="nestedatt--initial_events--user_define_outcome--rubric"></a>
### Nested Schema for `initial_events.user_define_outcome.rubric`

Read-Only:

- `file` (Attributes) (see [below for nested schema](#nestedatt--initial_events--user_define_outcome--rubric--file))
- `text` (Attributes) (see [below for nested schema](#nestedatt--initial_events--user_define_outcome--rubric--text))

<a id="nestedatt--initial_events--user_define_outcome--rubric--file"></a>
### Nested Schema for `initial_events.user_define_outcome.rubric.file`

Read-Only:

- `file_id` (String) ID of the rubric file.


<a id="nestedatt--initial_events--user_define_outcome--rubric--text"></a>
### Nested Schema for `initial_events.user_define_outcome.rubric.text`

Read-Only:

- `content` (String) Rubric content. Plain text or markdown — the grader treats it as freeform text.




<a id="nestedatt--initial_events--user_message"></a>
### Nested Schema for `initial_events.user_message`

Read-Only:

- `content` (Attributes List) Array of content blocks for the user message. (see [below for nested schema](#nestedatt--initial_events--user_message--content))

<a id="nestedatt--initial_events--user_message--content"></a>
### Nested Schema for `initial_events.user_message.content`

Read-Only:

- `document` (Attributes) (see [below for nested schema](#nestedatt--initial_events--user_message--content--document))
- `image` (Attributes) (see [below for nested schema](#nestedatt--initial_events--user_message--content--image))
- `text` (Attributes) (see [below for nested schema](#nestedatt--initial_events--user_message--content--text))

<a id="nestedatt--initial_events--user_message--content--document"></a>
### Nested Schema for `initial_events.user_message.content.document`

Read-Only:

- `context` (String) Additional context about the document for the model.
- `source` (Attributes) The source of the document data. (see [below for nested schema](#nestedatt--initial_events--user_message--content--document--source))
- `title` (String) The title of the document.

<a id="nestedatt--initial_events--user_message--content--document--source"></a>
### Nested Schema for `initial_events.user_message.content.document.source`

Read-Only:

- `base64` (Attributes) (see [below for nested schema](#nestedatt--initial_events--user_message--content--document--source--base64))
- `file` (Attributes) (see [below for nested schema](#nestedatt--initial_events--user_message--content--document--source--file))
- `text` (Attributes) (see [below for nested schema](#nestedatt--initial_events--user_message--content--document--source--text))
- `url` (Attributes) (see [below for nested schema](#nestedatt--initial_events--user_message--content--document--source--url))

<a id="nestedatt--initial_events--user_message--content--document--source--base64"></a>
### Nested Schema for `initial_events.user_message.content.document.source.base64`

Read-Only:

- `data` (String) Base64-encoded document data.
- `media_type` (String) MIME type of the document (e.g., "application/pdf").


<a id="nestedatt--initial_events--user_message--content--document--source--file"></a>
### Nested Schema for `initial_events.user_message.content.document.source.file`

Read-Only:

- `file_id` (String) ID of a previously uploaded file.


<a id="nestedatt--initial_events--user_message--content--document--source--text"></a>
### Nested Schema for `initial_events.user_message.content.document.source.text`

Read-Only:

- `data` (String) The plain text content.


<a id="nestedatt--initial_events--user_message--content--document--source--url"></a>
### Nested Schema for `initial_events.user_message.content.document.source.url`

Read-Only:

- `url` (String) URL of the document to fetch.




<a id="nestedatt--initial_events--user_message--content--image"></a>
### Nested Schema for `initial_events.user_message.content.image`

Read-Only:

- `source` (Attributes) The source of the image data. (see [below for nested schema](#nestedatt--initial_events--user_message--content--image--source))

<a id="nestedatt--initial_events--user_message--content--image--source"></a>
### Nested Schema for `initial_events.user_message.content.image.source`

Read-Only:

- `base64` (Attributes) (see [below for nested schema](#nestedatt--initial_events--user_message--content--image--source--base64))
- `file` (Attributes) (see [below for nested schema](#nestedatt--initial_events--user_message--content--image--source--file))
- `url` (Attributes) (see [below for nested schema](#nestedatt--initial_events--user_message--content--image--source--url))

<a id="nestedatt--initial_events--user_message--content--image--source--base64"></a>
### Nested Schema for `initial_events.user_message.content.image.source.base64`

Read-Only:

- `data` (String) Base64-encoded image data.
- `media_type` (String) MIME type of the image (e.g., "image/png", "image/jpeg", "image/gif", "image/webp").


<a id="nestedatt--initial_events--user_message--content--image--source--file"></a>
### Nested Schema for `initial_events.user_message.content.image.source.file`

Read-Only:

- `file_id` (String) ID of a previously uploaded file.


<a id="nestedatt--initial_events--user_message--content--image--source--url"></a>
### Nested Schema for `initial_events.user_message.content.image.source.url`

Read-Only:

- `url` (String) URL of the image to fetch.




<a id="nestedatt--initial_events--user_message--content--text"></a>
### Nested Schema for `initial_events.user_message.content.text`

Read-Only:

- `text` (String) The text content.





<a id="nestedatt--paused_reason"></a>
### Nested Schema for `paused_reason`

Read-Only:

- `error` (Attributes) (see [below for nested schema](#nestedatt--paused_reason--error))
- `manual` (Attributes) (see [below for nested schema](#nestedatt--paused_reason--manual))

<a id="nestedatt--paused_reason--error"></a>
### Nested Schema for `paused_reason.error`

Read-Only:

- `error` (Attributes) The failed run's error. (see [below for nested schema](#nestedatt--paused_reason--error--error))

<a id="nestedatt--paused_reason--error--error"></a>
### Nested Schema for `paused_reason.error.error`

Read-Only:

- `agent_archived_error` (Attributes) (see [below for nested schema](#nestedatt--paused_reason--error--error--agent_archived_error))
- `environment_archived_error` (Attributes) (see [below for nested schema](#nestedatt--paused_reason--error--error--environment_archived_error))
- `environment_not_found_error` (Attributes) (see [below for nested schema](#nestedatt--paused_reason--error--error--environment_not_found_error))
- `file_not_found_error` (Attributes) (see [below for nested schema](#nestedatt--paused_reason--error--error--file_not_found_error))
- `mcp_egress_blocked_error` (Attributes) (see [below for nested schema](#nestedatt--paused_reason--error--error--mcp_egress_blocked_error))
- `memory_store_archived_error` (Attributes) (see [below for nested schema](#nestedatt--paused_reason--error--error--memory_store_archived_error))
- `organization_disabled_error` (Attributes) (see [below for nested schema](#nestedatt--paused_reason--error--error--organization_disabled_error))
- `self_hosted_resources_unsupported_error` (Attributes) (see [below for nested schema](#nestedatt--paused_reason--error--error--self_hosted_resources_unsupported_error))
- `session_resource_not_found_error` (Attributes) (see [below for nested schema](#nestedatt--paused_reason--error--error--session_resource_not_found_error))
- `skill_not_found_error` (Attributes) (see [below for nested schema](#nestedatt--paused_reason--error--error--skill_not_found_error))
- `unknown_error` (Attributes) (see [below for nested schema](#nestedatt--paused_reason--error--error--unknown_error))
- `vault_archived_error` (Attributes) (see [below for nested schema](#nestedatt--paused_reason--error--error--vault_archived_error))
- `vault_not_found_error` (Attributes) (see [below for nested schema](#nestedatt--paused_reason--error--error--vault_not_found_error))
- `workspace_archived_error` (Attributes) (see [below for nested schema](#nestedatt--paused_reason--error--error--workspace_archived_error))

<a id="nestedatt--paused_reason--error--error--agent_archived_error"></a>
### Nested Schema for `paused_reason.error.error.agent_archived_error`


<a id="nestedatt--paused_reason--error--error--environment_archived_error"></a>
### Nested Schema for `paused_reason.error.error.environment_archived_error`


<a id="nestedatt--paused_reason--error--error--environment_not_found_error"></a>
### Nested Schema for `paused_reason.error.error.environment_not_found_error`


<a id="nestedatt--paused_reason--error--error--file_not_found_error"></a>
### Nested Schema for `paused_reason.error.error.file_not_found_error`


<a id="nestedatt--paused_reason--error--error--mcp_egress_blocked_error"></a>
### Nested Schema for `paused_reason.error.error.mcp_egress_blocked_error`


<a id="nestedatt--paused_reason--error--error--memory_store_archived_error"></a>
### Nested Schema for `paused_reason.error.error.memory_store_archived_error`


<a id="nestedatt--paused_reason--error--error--organization_disabled_error"></a>
### Nested Schema for `paused_reason.error.error.organization_disabled_error`


<a id="nestedatt--paused_reason--error--error--self_hosted_resources_unsupported_error"></a>
### Nested Schema for `paused_reason.error.error.self_hosted_resources_unsupported_error`


<a id="nestedatt--paused_reason--error--error--session_resource_not_found_error"></a>
### Nested Schema for `paused_reason.error.error.session_resource_not_found_error`


<a id="nestedatt--paused_reason--error--error--skill_not_found_error"></a>
### Nested Schema for `paused_reason.error.error.skill_not_found_error`


<a id="nestedatt--paused_reason--error--error--unknown_error"></a>
### Nested Schema for `paused_reason.error.error.unknown_error`


<a id="nestedatt--paused_reason--error--error--vault_archived_error"></a>
### Nested Schema for `paused_reason.error.error.vault_archived_error`


<a id="nestedatt--paused_reason--error--error--vault_not_found_error"></a>
### Nested Schema for `paused_reason.error.error.vault_not_found_error`


<a id="nestedatt--paused_reason--error--error--workspace_archived_error"></a>
### Nested Schema for `paused_reason.error.error.workspace_archived_error`




<a id="nestedatt--paused_reason--manual"></a>
### Nested Schema for `paused_reason.manual`



<a id="nestedatt--resources"></a>
### Nested Schema for `resources`

Read-Only:

- `file` (Attributes) (see [below for nested schema](#nestedatt--resources--file))
- `github_repository` (Attributes) (see [below for nested schema](#nestedatt--resources--github_repository))
- `memory_store` (Attributes) (see [below for nested schema](#nestedatt--resources--memory_store))

<a id="nestedatt--resources--file"></a>
### Nested Schema for `resources.file`

Read-Only:

- `file_id` (String) ID of a previously uploaded file.
- `mount_path` (String) Mount path in the container. Defaults to `/mnt/session/uploads/<file_id>`.


<a id="nestedatt--resources--github_repository"></a>
### Nested Schema for `resources.github_repository`

Read-Only:

- `checkout` (Attributes) Branch or commit to check out. Defaults to the repository's default branch. (see [below for nested schema](#nestedatt--resources--github_repository--checkout))
- `mount_path` (String) Mount path in the container. Defaults to `/workspace/<repo-name>`.
- `url` (String) Github URL of the repository

<a id="nestedatt--resources--github_repository--checkout"></a>
### Nested Schema for `resources.github_repository.checkout`

Read-Only:

- `branch` (Attributes) (see [below for nested schema](#nestedatt--resources--github_repository--checkout--branch))
- `commit` (Attributes) (see [below for nested schema](#nestedatt--resources--github_repository--checkout--commit))

<a id="nestedatt--resources--github_repository--checkout--branch"></a>
### Nested Schema for `resources.github_repository.checkout.branch`

Read-Only:

- `name` (String) Branch name to check out.


<a id="nestedatt--resources--github_repository--checkout--commit"></a>
### Nested Schema for `resources.github_repository.checkout.commit`

Read-Only:

- `sha` (String) Full commit SHA to check out.




<a id="nestedatt--resources--memory_store"></a>
### Nested Schema for `resources.memory_store`

Read-Only:

- `access` (String) Access mode for the mounted store. Defaults to `read_write`. `read_only` mounts the store as a read-only filesystem.
Available values: "read_write", "read_only".
- `instructions` (String) Per-attachment guidance for the agent on how to use this store. Rendered into the memory section of the system prompt. Max 4096 chars.
- `memory_store_id` (String) The memory store ID (memstore_...). Must belong to the caller's organization and workspace.



<a id="nestedatt--schedule"></a>
### Nested Schema for `schedule`

Read-Only:

- `cron` (Attributes) (see [below for nested schema](#nestedatt--schedule--cron))

<a id="nestedatt--schedule--cron"></a>
### Nested Schema for `schedule.cron`

Read-Only:

- `expression` (String) 5-field POSIX cron expression: minute hour day-of-month month day-of-week (e.g., "0 9 * * 1-5" for weekdays at 9am). Day-of-week is 0-7 where 0 and 7 both mean Sunday. Extended cron syntax - seconds or year fields, and the special characters L, W, #, and ? - is not supported, nor are predefined shortcuts (@daily).
- `last_run_at` (String) Time the most recent scheduled run actually started. Null until one completes; preserved after the deployment is archived. Manual runs do not update this.
- `timezone` (String) IANA timezone identifier (e.g., "America/Los_Angeles", "UTC").
- `upcoming_runs_at` (List of String) Up to 5 timestamps of upcoming cron occurrences. Non-empty for active and paused deployments (reflects what the schedule would do if unpaused); empty once the deployment is archived (`archived_at` set). Each fire is offset by a small per-schedule jitter, so a run will actually start at or shortly after its listed time.
