---
# generated by https://github.com/hashicorp/terraform-plugin-docs
page_title: "anthropic_beta_deployments Data Source - Anthropic"
subcategory: ""
description: |-
  
---

# anthropic_beta_deployments (Data Source)





<!-- schema generated by tfplugindocs -->
## Schema

### Optional

- `agent_id` (String) Filter by agent ID.
- `betas` (List of String) Values to send in the `anthropic-beta` header, in addition to `managed-agents-2026-04-01` (always sent) and the provider's `betas`.
- `created_at_gte` (String) Return deployments created at or after this time (inclusive).
- `created_at_lte` (String) Return deployments created at or before this time (inclusive).
- `include_archived` (Boolean) When true, includes archived deployments. Default: false (exclude archived).
- `max_items` (Number) Maximum number of items to fetch. If unset or 0, all items are fetched.
- `status` (String) Filter by status: `active` or `paused`. Omit for both. To include archived deployments, use `include_archived` instead; the two cannot be combined.
Available values: "active", "paused".

### Read-Only

- `items` (Attributes List) The items returned by the data source (see [below for nested schema](#nestedatt--items))

<a id="nestedatt--items"></a>
### Nested Schema for `items`

Read-Only:

- `agent` (Attributes) Reference to the agent this deployment runs, resolved to a concrete version. (see [below for nested schema](#nestedatt--items--agent))
- `archived_at` (String) Time the deployment was archived. Null if not archived.
- `async_tools` (Attributes) Whether the agent can keep working and respond to messages while its tool calls run. Applies to each session created from this deployment. (see [below for nested schema](#nestedatt--items--async_tools))
- `budget` (Attributes) Spend ceiling stamped onto each session created from this deployment. Absent when no budget is set. (see [below for nested schema](#nestedatt--items--budget))
- `created_at` (String) Time the deployment was created.
- `description` (String) Description of what the deployment does.
- `environment_id` (String) ID of the `environment` where sessions run.
- `id` (String) Unique identifier for this deployment.
- `initial_events` (Attributes List) Events sent to each session immediately after creation. (see [below for nested schema](#nestedatt--items--initial_events))
- `metadata` (Map of String) Arbitrary key-value metadata. Maximum 16 pairs.
- `name` (String) Human-readable name.
- `paused_reason` (Attributes) Why the deployment is `paused`. Non-null exactly when `status` is `paused`; null otherwise. (see [below for nested schema](#nestedatt--items--paused_reason))
- `resources` (Attributes List) Resources attached to sessions created from this deployment. Echoes the input minus write-only credentials. (see [below for nested schema](#nestedatt--items--resources))
- `schedule` (Attributes) Recurring cron schedule. Presence enables scheduled execution; null means manual-only. Includes computed timestamps (next fire times, last run) on the cron variant. (see [below for nested schema](#nestedatt--items--schedule))
- `status` (String) Computed status of the deployment: `active` or `paused`. Archived deployments report `active` with `archived_at` set.
Available values: "active", "paused".
- `updated_at` (String) Time the deployment was last updated.
- `vault_ids` (List of String) Vault IDs supplying stored credentials for sessions created from this deployment.

<a id="nestedatt--items--agent"></a>
### Nested Schema for `items.agent`

Read-Only:

- `id` (String)
- `version` (Number)


<a id="nestedatt--items--async_tools"></a>
### Nested Schema for `items.async_tools`

Read-Only:

- `disabled` (Attributes) (see [below for nested schema](#nestedatt--items--async_tools--disabled))
- `enabled` (Attributes) (see [below for nested schema](#nestedatt--items--async_tools--enabled))

<a id="nestedatt--items--async_tools--disabled"></a>
### Nested Schema for `items.async_tools.disabled`


<a id="nestedatt--items--async_tools--enabled"></a>
### Nested Schema for `items.async_tools.enabled`



<a id="nestedatt--items--budget"></a>
### Nested Schema for `items.budget`

Read-Only:

- `limit` (Attributes) (see [below for nested schema](#nestedatt--items--budget--limit))

<a id="nestedatt--items--budget--limit"></a>
### Nested Schema for `items.budget.limit`

Read-Only:

- `max_list_cost` (Attributes) Maximum list cost the session may accrue. List price is used regardless of any negotiated discount, so the cap fires at or before the actual charge. (see [below for nested schema](#nestedatt--items--budget--limit--max_list_cost))

<a id="nestedatt--items--budget--limit--max_list_cost"></a>
### Nested Schema for `items.budget.limit.max_list_cost`

Read-Only:

- `amount` (String) Amount in minor units of the currency, as an integer decimal string with no leading zeros: "2500" is $25.00 and "50" is fifty cents. A string rather than a number so no float rounding is ever applied.
- `currency` (String) Uppercase ISO-4217 currency code. `USD` is the only currency currently supported; the accepted set is closed and grows only when a new currency is priced.
Available values: "USD".




<a id="nestedatt--items--initial_events"></a>
### Nested Schema for `items.initial_events`

Read-Only:

- `system_message` (Attributes) (see [below for nested schema](#nestedatt--items--initial_events--system_message))
- `user_define_outcome` (Attributes) (see [below for nested schema](#nestedatt--items--initial_events--user_define_outcome))
- `user_message` (Attributes) (see [below for nested schema](#nestedatt--items--initial_events--user_message))

<a id="nestedatt--items--initial_events--system_message"></a>
### Nested Schema for `items.initial_events.system_message`

Read-Only:

- `content` (Attributes List) System content blocks to append. Text-only. (see [below for nested schema](#nestedatt--items--initial_events--system_message--content))

<a id="nestedatt--items--initial_events--system_message--content"></a>
### Nested Schema for `items.initial_events.system_message.content`

Read-Only:

- `text` (Attributes) (see [below for nested schema](#nestedatt--items--initial_events--system_message--content--text))

<a id="nestedatt--items--initial_events--system_message--content--text"></a>
### Nested Schema for `items.initial_events.system_message.content.text`

Read-Only:

- `text` (String) The text content.




<a id="nestedatt--items--initial_events--user_define_outcome"></a>
### Nested Schema for `items.initial_events.user_define_outcome`

Read-Only:

- `description` (String) What the agent should produce. This is the task specification.
- `max_iterations` (Number) Eval→revision cycles before giving up. Default 3, max 20.
- `rubric` (Attributes) How to grade the outcome. Text or file reference. (see [below for nested schema](#nestedatt--items--initial_events--user_define_outcome--rubric))

<a id="nestedatt--items--initial_events--user_define_outcome--rubric"></a>
### Nested Schema for `items.initial_events.user_define_outcome.rubric`

Read-Only:

- `file` (Attributes) (see [below for nested schema](#nestedatt--items--initial_events--user_define_outcome--rubric--file))
- `text` (Attributes) (see [below for nested schema](#nestedatt--items--initial_events--user_define_outcome--rubric--text))

<a id="nestedatt--items--initial_events--user_define_outcome--rubric--file"></a>
### Nested Schema for `items.initial_events.user_define_outcome.rubric.file`

Read-Only:

- `file_id` (String) ID of the rubric file.


<a id="nestedatt--items--initial_events--user_define_outcome--rubric--text"></a>
### Nested Schema for `items.initial_events.user_define_outcome.rubric.text`

Read-Only:

- `content` (String) Rubric content. Plain text or markdown — the grader treats it as freeform text.




<a id="nestedatt--items--initial_events--user_message"></a>
### Nested Schema for `items.initial_events.user_message`

Read-Only:

- `content` (Attributes List) Array of content blocks for the user message. (see [below for nested schema](#nestedatt--items--initial_events--user_message--content))

<a id="nestedatt--items--initial_events--user_message--content"></a>
### Nested Schema for `items.initial_events.user_message.content`

Read-Only:

- `document` (Attributes) (see [below for nested schema](#nestedatt--items--initial_events--user_message--content--document))
- `image` (Attributes) (see [below for nested schema](#nestedatt--items--initial_events--user_message--content--image))
- `text` (Attributes) (see [below for nested schema](#nestedatt--items--initial_events--user_message--content--text))

<a id="nestedatt--items--initial_events--user_message--content--document"></a>
### Nested Schema for `items.initial_events.user_message.content.document`

Read-Only:

- `context` (String) Additional context about the document for the model.
- `source` (Attributes) The source of the document data. (see [below for nested schema](#nestedatt--items--initial_events--user_message--content--document--source))
- `title` (String) The title of the document.

<a id="nestedatt--items--initial_events--user_message--content--document--source"></a>
### Nested Schema for `items.initial_events.user_message.content.document.source`

Read-Only:

- `base64` (Attributes) (see [below for nested schema](#nestedatt--items--initial_events--user_message--content--document--source--base64))
- `file` (Attributes) (see [below for nested schema](#nestedatt--items--initial_events--user_message--content--document--source--file))
- `text` (Attributes) (see [below for nested schema](#nestedatt--items--initial_events--user_message--content--document--source--text))
- `url` (Attributes) (see [below for nested schema](#nestedatt--items--initial_events--user_message--content--document--source--url))

<a id="nestedatt--items--initial_events--user_message--content--document--source--base64"></a>
### Nested Schema for `items.initial_events.user_message.content.document.source.base64`

Read-Only:

- `data` (String) Base64-encoded document data.
- `media_type` (String) MIME type of the document (e.g., "application/pdf").


<a id="nestedatt--items--initial_events--user_message--content--document--source--file"></a>
### Nested Schema for `items.initial_events.user_message.content.document.source.file`

Read-Only:

- `file_id` (String) ID of a previously uploaded file.


<a id="nestedatt--items--initial_events--user_message--content--document--source--text"></a>
### Nested Schema for `items.initial_events.user_message.content.document.source.text`

Read-Only:

- `data` (String) The plain text content.


<a id="nestedatt--items--initial_events--user_message--content--document--source--url"></a>
### Nested Schema for `items.initial_events.user_message.content.document.source.url`

Read-Only:

- `url` (String) URL of the document to fetch.




<a id="nestedatt--items--initial_events--user_message--content--image"></a>
### Nested Schema for `items.initial_events.user_message.content.image`

Read-Only:

- `source` (Attributes) The source of the image data. (see [below for nested schema](#nestedatt--items--initial_events--user_message--content--image--source))

<a id="nestedatt--items--initial_events--user_message--content--image--source"></a>
### Nested Schema for `items.initial_events.user_message.content.image.source`

Read-Only:

- `base64` (Attributes) (see [below for nested schema](#nestedatt--items--initial_events--user_message--content--image--source--base64))
- `file` (Attributes) (see [below for nested schema](#nestedatt--items--initial_events--user_message--content--image--source--file))
- `url` (Attributes) (see [below for nested schema](#nestedatt--items--initial_events--user_message--content--image--source--url))

<a id="nestedatt--items--initial_events--user_message--content--image--source--base64"></a>
### Nested Schema for `items.initial_events.user_message.content.image.source.base64`

Read-Only:

- `data` (String) Base64-encoded image data.
- `media_type` (String) MIME type of the image (e.g., "image/png", "image/jpeg", "image/gif", "image/webp").


<a id="nestedatt--items--initial_events--user_message--content--image--source--file"></a>
### Nested Schema for `items.initial_events.user_message.content.image.source.file`

Read-Only:

- `file_id` (String) ID of a previously uploaded file.


<a id="nestedatt--items--initial_events--user_message--content--image--source--url"></a>
### Nested Schema for `items.initial_events.user_message.content.image.source.url`

Read-Only:

- `url` (String) URL of the image to fetch.




<a id="nestedatt--items--initial_events--user_message--content--text"></a>
### Nested Schema for `items.initial_events.user_message.content.text`

Read-Only:

- `text` (String) The text content.





<a id="nestedatt--items--paused_reason"></a>
### Nested Schema for `items.paused_reason`

Read-Only:

- `error` (Attributes) (see [below for nested schema](#nestedatt--items--paused_reason--error))
- `manual` (Attributes) (see [below for nested schema](#nestedatt--items--paused_reason--manual))

<a id="nestedatt--items--paused_reason--error"></a>
### Nested Schema for `items.paused_reason.error`

Read-Only:

- `error` (Attributes) The failed run's error. (see [below for nested schema](#nestedatt--items--paused_reason--error--error))

<a id="nestedatt--items--paused_reason--error--error"></a>
### Nested Schema for `items.paused_reason.error.error`

Read-Only:

- `agent_archived_error` (Attributes) (see [below for nested schema](#nestedatt--items--paused_reason--error--error--agent_archived_error))
- `environment_archived_error` (Attributes) (see [below for nested schema](#nestedatt--items--paused_reason--error--error--environment_archived_error))
- `environment_not_found_error` (Attributes) (see [below for nested schema](#nestedatt--items--paused_reason--error--error--environment_not_found_error))
- `file_not_found_error` (Attributes) (see [below for nested schema](#nestedatt--items--paused_reason--error--error--file_not_found_error))
- `mcp_egress_blocked_error` (Attributes) (see [below for nested schema](#nestedatt--items--paused_reason--error--error--mcp_egress_blocked_error))
- `memory_store_archived_error` (Attributes) (see [below for nested schema](#nestedatt--items--paused_reason--error--error--memory_store_archived_error))
- `organization_disabled_error` (Attributes) (see [below for nested schema](#nestedatt--items--paused_reason--error--error--organization_disabled_error))
- `self_hosted_resources_unsupported_error` (Attributes) (see [below for nested schema](#nestedatt--items--paused_reason--error--error--self_hosted_resources_unsupported_error))
- `session_resource_not_found_error` (Attributes) (see [below for nested schema](#nestedatt--items--paused_reason--error--error--session_resource_not_found_error))
- `skill_not_found_error` (Attributes) (see [below for nested schema](#nestedatt--items--paused_reason--error--error--skill_not_found_error))
- `unknown_error` (Attributes) (see [below for nested schema](#nestedatt--items--paused_reason--error--error--unknown_error))
- `vault_archived_error` (Attributes) (see [below for nested schema](#nestedatt--items--paused_reason--error--error--vault_archived_error))
- `vault_not_found_error` (Attributes) (see [below for nested schema](#nestedatt--items--paused_reason--error--error--vault_not_found_error))
- `workspace_archived_error` (Attributes) (see [below for nested schema](#nestedatt--items--paused_reason--error--error--workspace_archived_error))

<a id="nestedatt--items--paused_reason--error--error--agent_archived_error"></a>
### Nested Schema for `items.paused_reason.error.error.agent_archived_error`


<a id="nestedatt--items--paused_reason--error--error--environment_archived_error"></a>
### Nested Schema for `items.paused_reason.error.error.environment_archived_error`


<a id="nestedatt--items--paused_reason--error--error--environment_not_found_error"></a>
### Nested Schema for `items.paused_reason.error.error.environment_not_found_error`


<a id="nestedatt--items--paused_reason--error--error--file_not_found_error"></a>
### Nested Schema for `items.paused_reason.error.error.file_not_found_error`


<a id="nestedatt--items--paused_reason--error--error--mcp_egress_blocked_error"></a>
### Nested Schema for `items.paused_reason.error.error.mcp_egress_blocked_error`


<a id="nestedatt--items--paused_reason--error--error--memory_store_archived_error"></a>
### Nested Schema for `items.paused_reason.error.error.memory_store_archived_error`


<a id="nestedatt--items--paused_reason--error--error--organization_disabled_error"></a>
### Nested Schema for `items.paused_reason.error.error.organization_disabled_error`


<a id="nestedatt--items--paused_reason--error--error--self_hosted_resources_unsupported_error"></a>
### Nested Schema for `items.paused_reason.error.error.self_hosted_resources_unsupported_error`


<a id="nestedatt--items--paused_reason--error--error--session_resource_not_found_error"></a>
### Nested Schema for `items.paused_reason.error.error.session_resource_not_found_error`


<a id="nestedatt--items--paused_reason--error--error--skill_not_found_error"></a>
### Nested Schema for `items.paused_reason.error.error.skill_not_found_error`


<a id="nestedatt--items--paused_reason--error--error--unknown_error"></a>
### Nested Schema for `items.paused_reason.error.error.unknown_error`


<a id="nestedatt--items--paused_reason--error--error--vault_archived_error"></a>
### Nested Schema for `items.paused_reason.error.error.vault_archived_error`


<a id="nestedatt--items--paused_reason--error--error--vault_not_found_error"></a>
### Nested Schema for `items.paused_reason.error.error.vault_not_found_error`


<a id="nestedatt--items--paused_reason--error--error--workspace_archived_error"></a>
### Nested Schema for `items.paused_reason.error.error.workspace_archived_error`




<a id="nestedatt--items--paused_reason--manual"></a>
### Nested Schema for `items.paused_reason.manual`



<a id="nestedatt--items--resources"></a>
### Nested Schema for `items.resources`

Read-Only:

- `file` (Attributes) (see [below for nested schema](#nestedatt--items--resources--file))
- `github_repository` (Attributes) (see [below for nested schema](#nestedatt--items--resources--github_repository))
- `memory_store` (Attributes) (see [below for nested schema](#nestedatt--items--resources--memory_store))

<a id="nestedatt--items--resources--file"></a>
### Nested Schema for `items.resources.file`

Read-Only:

- `file_id` (String) ID of a previously uploaded file.
- `mount_path` (String) Mount path in the container. Defaults to `/mnt/session/uploads/<file_id>`.


<a id="nestedatt--items--resources--github_repository"></a>
### Nested Schema for `items.resources.github_repository`

Read-Only:

- `checkout` (Attributes) Branch or commit to check out. Defaults to the repository's default branch. (see [below for nested schema](#nestedatt--items--resources--github_repository--checkout))
- `mount_path` (String) Mount path in the container. Defaults to `/workspace/<repo-name>`.
- `url` (String) Github URL of the repository

<a id="nestedatt--items--resources--github_repository--checkout"></a>
### Nested Schema for `items.resources.github_repository.checkout`

Read-Only:

- `branch` (Attributes) (see [below for nested schema](#nestedatt--items--resources--github_repository--checkout--branch))
- `commit` (Attributes) (see [below for nested schema](#nestedatt--items--resources--github_repository--checkout--commit))

<a id="nestedatt--items--resources--github_repository--checkout--branch"></a>
### Nested Schema for `items.resources.github_repository.checkout.branch`

Read-Only:

- `name` (String) Branch name to check out.


<a id="nestedatt--items--resources--github_repository--checkout--commit"></a>
### Nested Schema for `items.resources.github_repository.checkout.commit`

Read-Only:

- `sha` (String) Full commit SHA to check out.




<a id="nestedatt--items--resources--memory_store"></a>
### Nested Schema for `items.resources.memory_store`

Read-Only:

- `access` (String) Access mode for the mounted store. Defaults to `read_write`. `read_only` mounts the store as a read-only filesystem.
Available values: "read_write", "read_only".
- `instructions` (String) Per-attachment guidance for the agent on how to use this store. Rendered into the memory section of the system prompt. Max 4096 chars.
- `memory_store_id` (String) The memory store ID (memstore_...). Must belong to the caller's organization and workspace.



<a id="nestedatt--items--schedule"></a>
### Nested Schema for `items.schedule`

Read-Only:

- `cron` (Attributes) (see [below for nested schema](#nestedatt--items--schedule--cron))

<a id="nestedatt--items--schedule--cron"></a>
### Nested Schema for `items.schedule.cron`

Read-Only:

- `expression` (String) 5-field POSIX cron expression: minute hour day-of-month month day-of-week (e.g., "0 9 * * 1-5" for weekdays at 9am). Day-of-week is 0-7 where 0 and 7 both mean Sunday. Extended cron syntax - seconds or year fields, and the special characters L, W, #, and ? - is not supported, nor are predefined shortcuts (@daily).
- `last_run_at` (String) Time the most recent scheduled run actually started. Null until one completes; preserved after the deployment is archived. Manual runs do not update this.
- `timezone` (String) IANA timezone identifier (e.g., "America/Los_Angeles", "UTC").
- `upcoming_runs_at` (List of String) Up to 5 timestamps of upcoming cron occurrences. Non-empty for active and paused deployments (reflects what the schedule would do if unpaused); empty once the deployment is archived (`archived_at` set). Each fire is offset by a small per-schedule jitter, so a run will actually start at or shortly after its listed time.
