---
# generated by https://github.com/hashicorp/terraform-plugin-docs
page_title: "anthropic_beta_effective_spend_limits Data Source - Anthropic"
subcategory: ""
description: |-
  
---

# anthropic_beta_effective_spend_limits (Data Source)





<!-- schema generated by tfplugindocs -->
## Schema

### Optional

- `max_items` (Number) Maximum number of items to fetch. If unset or 0, all items are fetched.
- `period` (List of String) Restrict the report to these limit periods. Omit to return one row per period each member resolves a spend limit for.
An empty list matches nothing.
- `user_ids` (List of String) Restrict the report to these members, by tagged user ID (`user_...`). At most 100 entries.
An empty list matches nothing.

### Read-Only

- `items` (Attributes List) The items returned by the data source (see [below for nested schema](#nestedatt--items))

<a id="nestedatt--items"></a>
### Nested Schema for `items`

Read-Only:

- `actor` (Attributes) (see [below for nested schema](#nestedatt--items--actor))
- `amount` (String) Effective limit amount as a non-negative integer decimal string in the minor unit of `currency` (cents for USD). `null` means no limit applies for this row's `period` — each period resolves independently, so another period may still cap this member.
- `auto_raise` (Attributes) The `auto_raise` of the limit that `spend_limit_id` identifies: `null` unless `source` is the member's own per-user limit (type `user`) and that limit has an automatic raise. (see [below for nested schema](#nestedatt--items--auto_raise))
- `currency` (String) ISO 4217 code of the organization's billing currency; the unit for `amount` and `period_to_date_spend`.
- `period` (String) Period this row's effective limit and spend are reported for.
Available values: "daily", "monthly", "weekly".
- `period_to_date_spend` (String) The member's spend so far in the current period, as a non-negative decimal string in the minor unit of `currency` (cents for USD). May carry fractional minor units up to three decimal places (e.g. `"12050.5"`) — metered usage is not rounded to whole cents. Reads as `"0"` when the spend reading is temporarily unavailable.
- `scope` (Attributes) (see [below for nested schema](#nestedatt--items--scope))
- `source` (Attributes) (see [below for nested schema](#nestedatt--items--source))
- `spend_limit_id` (String)

<a id="nestedatt--items--actor"></a>
### Nested Schema for `items.actor`

Read-Only:

- `scoped_api_key_actor` (Attributes) (see [below for nested schema](#nestedatt--items--actor--scoped_api_key_actor))
- `user_actor` (Attributes) Actor type. Always `user_actor`. (see [below for nested schema](#nestedatt--items--actor--user_actor))

<a id="nestedatt--items--actor--scoped_api_key_actor"></a>
### Nested Schema for `items.actor.scoped_api_key_actor`

Read-Only:

- `scoped_api_key_id` (String)


<a id="nestedatt--items--actor--user_actor"></a>
### Nested Schema for `items.actor.user_actor`

Read-Only:

- `deleted` (Boolean) True only when the underlying account has been deleted.
- `email_address` (String) The user's email address. Null when the account is unavailable or has been deleted.
- `name` (String) The user's current display name. Null when the account is unavailable, has been deleted, or has no name set.
- `user_id` (String) Tagged ID of the user.



<a id="nestedatt--items--auto_raise"></a>
### Nested Schema for `items.auto_raise`

Read-Only:

- `expires_at` (String) RFC 3339 datetime at which the raise expires: the start of the limit's next period. The limit keeps the raised amount until Anthropic reverts it some time later, so this can be in the past.
- `reverts_to` (Attributes) What the revert does: restore the member's earlier per-user amount, or remove this limit so an inherited one applies again. (see [below for nested schema](#nestedatt--items--auto_raise--reverts_to))
- `spend_limit_increase_request_id` (String) Tagged ID (`slir_...`) of the spend-limit increase request whose automatic approval set this limit.

<a id="nestedatt--items--auto_raise--reverts_to"></a>
### Nested Schema for `items.auto_raise.reverts_to`

Read-Only:

- `amount` (Attributes) Always `amount` for this variant. (see [below for nested schema](#nestedatt--items--auto_raise--reverts_to--amount))
- `inherited` (Attributes) Always `inherited` for this variant. (see [below for nested schema](#nestedatt--items--auto_raise--reverts_to--inherited))

<a id="nestedatt--items--auto_raise--reverts_to--amount"></a>
### Nested Schema for `items.auto_raise.reverts_to.amount`

Read-Only:

- `amount` (String) The per-user limit the member had before the raise, as a non-negative integer decimal string in the minor unit of the limit's `currency`.


<a id="nestedatt--items--auto_raise--reverts_to--inherited"></a>
### Nested Schema for `items.auto_raise.reverts_to.inherited`




<a id="nestedatt--items--scope"></a>
### Nested Schema for `items.scope`

Read-Only:

- `organization` (Attributes) (see [below for nested schema](#nestedatt--items--scope--organization))
- `organization_service` (Attributes) (see [below for nested schema](#nestedatt--items--scope--organization_service))
- `rbac_group` (Attributes) (see [below for nested schema](#nestedatt--items--scope--rbac_group))
- `seat_tier` (Attributes) (see [below for nested schema](#nestedatt--items--scope--seat_tier))
- `usage_tier` (Attributes) Scope type. Always `usage_tier` for this scope. (see [below for nested schema](#nestedatt--items--scope--usage_tier))
- `user` (Attributes) Scope type. Always `user` for this scope. (see [below for nested schema](#nestedatt--items--scope--user))
- `workspace` (Attributes) Scope type. Always `workspace` for this scope. (see [below for nested schema](#nestedatt--items--scope--workspace))

<a id="nestedatt--items--scope--organization"></a>
### Nested Schema for `items.scope.organization`


<a id="nestedatt--items--scope--organization_service"></a>
### Nested Schema for `items.scope.organization_service`

Read-Only:

- `service` (String)


<a id="nestedatt--items--scope--rbac_group"></a>
### Nested Schema for `items.scope.rbac_group`

Read-Only:

- `rbac_group_id` (String)


<a id="nestedatt--items--scope--seat_tier"></a>
### Nested Schema for `items.scope.seat_tier`

Read-Only:

- `seat_tier` (String)


<a id="nestedatt--items--scope--usage_tier"></a>
### Nested Schema for `items.scope.usage_tier`


<a id="nestedatt--items--scope--user"></a>
### Nested Schema for `items.scope.user`

Read-Only:

- `user_id` (String) Tagged ID of the member the spend limit applies to.


<a id="nestedatt--items--scope--workspace"></a>
### Nested Schema for `items.scope.workspace`

Read-Only:

- `workspace_id` (String) Tagged ID of the workspace the spend limit applies to.



<a id="nestedatt--items--source"></a>
### Nested Schema for `items.source`

Read-Only:

- `organization` (Attributes) (see [below for nested schema](#nestedatt--items--source--organization))
- `organization_service` (Attributes) (see [below for nested schema](#nestedatt--items--source--organization_service))
- `rbac_group` (Attributes) (see [below for nested schema](#nestedatt--items--source--rbac_group))
- `seat_tier` (Attributes) (see [below for nested schema](#nestedatt--items--source--seat_tier))
- `usage_tier` (Attributes) Scope type. Always `usage_tier` for this scope. (see [below for nested schema](#nestedatt--items--source--usage_tier))
- `user` (Attributes) Scope type. Always `user` for this scope. (see [below for nested schema](#nestedatt--items--source--user))
- `workspace` (Attributes) Scope type. Always `workspace` for this scope. (see [below for nested schema](#nestedatt--items--source--workspace))

<a id="nestedatt--items--source--organization"></a>
### Nested Schema for `items.source.organization`


<a id="nestedatt--items--source--organization_service"></a>
### Nested Schema for `items.source.organization_service`

Read-Only:

- `service` (String)


<a id="nestedatt--items--source--rbac_group"></a>
### Nested Schema for `items.source.rbac_group`

Read-Only:

- `rbac_group_id` (String)


<a id="nestedatt--items--source--seat_tier"></a>
### Nested Schema for `items.source.seat_tier`

Read-Only:

- `seat_tier` (String)


<a id="nestedatt--items--source--usage_tier"></a>
### Nested Schema for `items.source.usage_tier`


<a id="nestedatt--items--source--user"></a>
### Nested Schema for `items.source.user`

Read-Only:

- `user_id` (String) Tagged ID of the member the spend limit applies to.


<a id="nestedatt--items--source--workspace"></a>
### Nested Schema for `items.source.workspace`

Read-Only:

- `workspace_id` (String) Tagged ID of the workspace the spend limit applies to.
