---
# generated by https://github.com/hashicorp/terraform-plugin-docs
page_title: "anthropic_beta_environment Data Source - Anthropic"
subcategory: ""
description: |-
  Unified Environment resource for both cloud and self-hosted environments.
---

# anthropic_beta_environment (Data Source)

Unified Environment resource for both cloud and self-hosted environments.



<!-- schema generated by tfplugindocs -->
## Schema

### Required

- `environment_id` (String)

### Optional

- `betas` (List of String) Values to send in the `anthropic-beta` header, in addition to `managed-agents-2026-04-01` (always sent) and the provider's `betas`.

### Read-Only

- `archived_at` (String) RFC 3339 timestamp when environment was archived, or null if not archived
- `config` (Attributes) Environment configuration (either Anthropic Cloud or self-hosted) (see [below for nested schema](#nestedatt--config))
- `created_at` (String) RFC 3339 timestamp when environment was created
- `description` (String) User-provided description for the environment; null when unset
- `id` (String) The ID of this resource.
- `metadata` (Map of String) User-provided metadata key-value pairs
- `name` (String) Human-readable name for the environment
- `scope` (String) The visibility scope for this environment. 'organization' means visible to all accounts. 'account' means visible only to the owning account.
Available values: "organization", "account".
- `updated_at` (String) RFC 3339 timestamp when environment was last updated

<a id="nestedatt--config"></a>
### Nested Schema for `config`

Read-Only:

- `cloud` (Attributes) Environment type (see [below for nested schema](#nestedatt--config--cloud))
- `self_hosted` (Attributes) Environment type (see [below for nested schema](#nestedatt--config--self_hosted))

<a id="nestedatt--config--cloud"></a>
### Nested Schema for `config.cloud`

Read-Only:

- `networking` (Attributes) Network configuration policy. (see [below for nested schema](#nestedatt--config--cloud--networking))
- `packages` (Attributes) Package manager configuration. (see [below for nested schema](#nestedatt--config--cloud--packages))

<a id="nestedatt--config--cloud--networking"></a>
### Nested Schema for `config.cloud.networking`

Read-Only:

- `limited` (Attributes) Network policy type (see [below for nested schema](#nestedatt--config--cloud--networking--limited))
- `unrestricted` (Attributes) Network policy type (see [below for nested schema](#nestedatt--config--cloud--networking--unrestricted))

<a id="nestedatt--config--cloud--networking--limited"></a>
### Nested Schema for `config.cloud.networking.limited`

Read-Only:

- `allow_mcp_servers` (Boolean) Permits outbound access to MCP server endpoints configured on the agent, beyond those listed in the `allowed_hosts` array.
- `allow_package_managers` (Boolean) Permits outbound access to public package registries (PyPI, npm, etc.) beyond those listed in the `allowed_hosts` array.
- `allowed_hosts` (List of String) Specifies domains the container can reach.


<a id="nestedatt--config--cloud--networking--unrestricted"></a>
### Nested Schema for `config.cloud.networking.unrestricted`



<a id="nestedatt--config--cloud--packages"></a>
### Nested Schema for `config.cloud.packages`

Read-Only:

- `apt` (List of String) Ubuntu/Debian packages to install
- `cargo` (List of String) Rust packages to install
- `gem` (List of String) Ruby packages to install
- `go` (List of String) Go packages to install
- `npm` (List of String) Node.js packages to install
- `pip` (List of String) Python packages to install
- `type` (String) Package configuration type
Available values: "packages".



<a id="nestedatt--config--self_hosted"></a>
### Nested Schema for `config.self_hosted`
