---
# generated by https://github.com/hashicorp/terraform-plugin-docs
page_title: "anthropic_beta_environments Data Source - Anthropic"
subcategory: ""
description: |-
  
---

# anthropic_beta_environments (Data Source)





<!-- schema generated by tfplugindocs -->
## Schema

### Optional

- `betas` (List of String) Values to send in the `anthropic-beta` header, in addition to `managed-agents-2026-04-01` (always sent) and the provider's `betas`.
- `include_archived` (Boolean) Include archived environments in the response
- `max_items` (Number) Maximum number of items to fetch. If unset or 0, all items are fetched.

### Read-Only

- `items` (Attributes List) The items returned by the data source (see [below for nested schema](#nestedatt--items))

<a id="nestedatt--items"></a>
### Nested Schema for `items`

Read-Only:

- `archived_at` (String) RFC 3339 timestamp when environment was archived, or null if not archived
- `config` (Attributes) Environment configuration (either Anthropic Cloud or self-hosted) (see [below for nested schema](#nestedatt--items--config))
- `created_at` (String) RFC 3339 timestamp when environment was created
- `description` (String) User-provided description for the environment; null when unset
- `id` (String) Environment identifier (e.g., 'env_...')
- `metadata` (Map of String) User-provided metadata key-value pairs
- `name` (String) Human-readable name for the environment
- `scope` (String) The visibility scope for this environment. 'organization' means visible to all accounts. 'account' means visible only to the owning account.
Available values: "organization", "account".
- `updated_at` (String) RFC 3339 timestamp when environment was last updated

<a id="nestedatt--items--config"></a>
### Nested Schema for `items.config`

Read-Only:

- `cloud` (Attributes) Environment type (see [below for nested schema](#nestedatt--items--config--cloud))
- `self_hosted` (Attributes) Environment type (see [below for nested schema](#nestedatt--items--config--self_hosted))

<a id="nestedatt--items--config--cloud"></a>
### Nested Schema for `items.config.cloud`

Read-Only:

- `networking` (Attributes) Network configuration policy. (see [below for nested schema](#nestedatt--items--config--cloud--networking))
- `packages` (Attributes) Package manager configuration. (see [below for nested schema](#nestedatt--items--config--cloud--packages))

<a id="nestedatt--items--config--cloud--networking"></a>
### Nested Schema for `items.config.cloud.networking`

Read-Only:

- `limited` (Attributes) Network policy type (see [below for nested schema](#nestedatt--items--config--cloud--networking--limited))
- `unrestricted` (Attributes) Network policy type (see [below for nested schema](#nestedatt--items--config--cloud--networking--unrestricted))

<a id="nestedatt--items--config--cloud--networking--limited"></a>
### Nested Schema for `items.config.cloud.networking.limited`

Read-Only:

- `allow_mcp_servers` (Boolean) Permits outbound access to MCP server endpoints configured on the agent, beyond those listed in the `allowed_hosts` array.
- `allow_package_managers` (Boolean) Permits outbound access to public package registries (PyPI, npm, etc.) beyond those listed in the `allowed_hosts` array.
- `allowed_hosts` (List of String) Specifies domains the container can reach.


<a id="nestedatt--items--config--cloud--networking--unrestricted"></a>
### Nested Schema for `items.config.cloud.networking.unrestricted`



<a id="nestedatt--items--config--cloud--packages"></a>
### Nested Schema for `items.config.cloud.packages`

Read-Only:

- `apt` (List of String) Ubuntu/Debian packages to install
- `cargo` (List of String) Rust packages to install
- `gem` (List of String) Ruby packages to install
- `go` (List of String) Go packages to install
- `npm` (List of String) Node.js packages to install
- `pip` (List of String) Python packages to install
- `type` (String) Package configuration type
Available values: "packages".



<a id="nestedatt--items--config--self_hosted"></a>
### Nested Schema for `items.config.self_hosted`
