---
# generated by https://github.com/hashicorp/terraform-plugin-docs
page_title: "anthropic_beta_external_storage Data Source - Anthropic"
subcategory: ""
description: |-
  A storage bucket in your organization's own cloud account. Anthropic writes inference data to it from each workspace it is attached to.
  It needs an organization-level credential. The API returns a 404 if Anthropic has not enabled External Storage for your organization.
  A create also activates the storage, which is when Anthropic checks the bucket, so set up the bucket and Anthropic's access to it first. If a check fails, the apply fails and shows the failed checks, and the next apply replaces the storage. Access to a Google Cloud Storage bucket takes 10 minutes to work after it is granted. Terraform doesn't activate storage that it imports. To use the storage, attach it to a workspace with inference_data_privacy on anthropic_beta_workspace.
  The API refuses to delete storage that is in use. A destroy, or a change that replaces the storage, then fails with the API's message, and Terraform keeps the storage in its state. On draining storage a refused delete can start a removal that cannot be undone: status.draining.removal_started is then true, and another destroy finishes the removal.
---

# anthropic_beta_external_storage (Data Source)

A storage bucket in your organization's own cloud account. Anthropic writes inference data to it from each workspace it is attached to.

It needs an organization-level credential. The API returns a 404 if Anthropic has not enabled External Storage for your organization.

A create also activates the storage, which is when Anthropic checks the bucket, so set up the bucket and Anthropic's access to it first. If a check fails, the apply fails and shows the failed checks, and the next apply replaces the storage. Access to a Google Cloud Storage bucket takes 10 minutes to work after it is granted. Terraform doesn't activate storage that it imports. To use the storage, attach it to a workspace with `inference_data_privacy` on `anthropic_beta_workspace`.

The API refuses to delete storage that is in use. A destroy, or a change that replaces the storage, then fails with the API's message, and Terraform keeps the storage in its state. On `draining` storage a refused delete can start a removal that cannot be undone: `status.draining.removal_started` is then true, and another destroy finishes the removal.



<!-- schema generated by tfplugindocs -->
## Schema

### Required

- `external_storage_id` (String) The External Storage ID, which starts with `estrg_`. Through Claude Platform on AWS, storage whose `provider_config.type` is `aws` has its bucket ARN as its ID instead: `arn:<partition>:s3:::<bucket_name>`, where `<partition>` is the partition of the bucket's region.

### Optional

- `betas` (List of String) Values to send in the `anthropic-beta` header, in addition to `efs-2026-10-01` (always sent) and the provider's `betas`.

### Read-Only

- `created_at` (String)
- `display_name` (String) Human-friendly display name. Null if none was set.
- `id` (String) The External Storage ID, which starts with `estrg_`. Through Claude Platform on AWS, storage whose `provider_config.type` is `aws` has its bucket ARN as its ID instead: `arn:<partition>:s3:::<bucket_name>`, where `<partition>` is the partition of the bucket's region.
- `provider_config` (Attributes) (see [below for nested schema](#nestedatt--provider_config))
- `setup_template_version` (String) The version of Anthropic's setup template whose IAM role names this storage was found to use at activation. Null if no version was recorded, as for storage not yet activated or not on S3.
- `status` (Attributes) (see [below for nested schema](#nestedatt--status))
- `updated_at` (String)
- `user_profile_id` (String) The user profile the storage is bound to, or null.

<a id="nestedatt--provider_config"></a>
### Nested Schema for `provider_config`

Read-Only:

- `aws` (Attributes) (see [below for nested schema](#nestedatt--provider_config--aws))
- `gcp` (Attributes) (see [below for nested schema](#nestedatt--provider_config--gcp))

<a id="nestedatt--provider_config--aws"></a>
### Nested Schema for `provider_config.aws`

Read-Only:

- `account_id` (String) 12-digit ID of the AWS account that owns the bucket.
- `bucket_name` (String) The bucket's name, without `s3://`.
- `region` (String) The bucket's AWS region.


<a id="nestedatt--provider_config--gcp"></a>
### Nested Schema for `provider_config.gcp`

Read-Only:

- `bucket_name` (String) The bucket's name, without `gs://`.
- `project_number` (String) Number of the Google Cloud project that holds the bucket.
- `region` (String) The bucket's Google Cloud region.



<a id="nestedatt--status"></a>
### Nested Schema for `status`

Read-Only:

- `active` (Attributes) (see [below for nested schema](#nestedatt--status--active))
- `available` (Attributes) (see [below for nested schema](#nestedatt--status--available))
- `draining` (Attributes) (see [below for nested schema](#nestedatt--status--draining))
- `pending_configuration` (Attributes) (see [below for nested schema](#nestedatt--status--pending_configuration))

<a id="nestedatt--status--active"></a>
### Nested Schema for `status.active`

Read-Only:

- `healthy` (Boolean) Whether the bucket passed its latest recorded check. It can stay `true` after the bucket stops working, so don't use it for monitoring.
- `last_checked_at` (String) When the bucket's latest recorded check ran, in RFC 3339.


<a id="nestedatt--status--available"></a>
### Nested Schema for `status.available`

Read-Only:

- `healthy` (Boolean) Whether the bucket passed its latest recorded check. It can stay `true` after the bucket stops working, so don't use it for monitoring.
- `last_checked_at` (String) When the bucket's latest recorded check ran, in RFC 3339.


<a id="nestedatt--status--draining"></a>
### Nested Schema for `status.draining`

Read-Only:

- `healthy` (Boolean) Whether the bucket passed its latest recorded check. It can stay `true` after the bucket stops working, so don't use it for monitoring.
- `last_checked_at` (String) When the bucket's latest recorded check ran, in RFC 3339.
- `removal_started` (Boolean) True once a delete has started removing this storage, which can't be undone. It then can't be attached, and another delete finishes the removal.


<a id="nestedatt--status--pending_configuration"></a>
### Nested Schema for `status.pending_configuration`
