---
# generated by https://github.com/hashicorp/terraform-plugin-docs
page_title: "anthropic_beta_external_storages Data Source - Anthropic"
subcategory: ""
description: |-
  
---

# anthropic_beta_external_storages (Data Source)





<!-- schema generated by tfplugindocs -->
## Schema

### Optional

- `betas` (List of String) Values to send in the `anthropic-beta` header, in addition to `efs-2026-10-01` (always sent) and the provider's `betas`.
- `max_items` (Number) Maximum number of items to fetch. If unset or 0, all items are fetched.
- `user_profile_ids` (List of String) Returns only External Storage bound to one of these user profile IDs (`uprof_...`). An empty entry matches storage bound to no user profile. At most 10 entries, counting repeats.
An empty list matches nothing.

### Read-Only

- `items` (Attributes List) The items returned by the data source (see [below for nested schema](#nestedatt--items))

<a id="nestedatt--items"></a>
### Nested Schema for `items`

Read-Only:

- `created_at` (String)
- `display_name` (String) Human-friendly display name. Null if none was set.
- `id` (String) The External Storage ID, which starts with `estrg_`. Through Claude Platform on AWS, storage whose `provider_config.type` is `aws` has its bucket ARN as its ID instead: `arn:<partition>:s3:::<bucket_name>`, where `<partition>` is the partition of the bucket's region.
- `provider_config` (Attributes) (see [below for nested schema](#nestedatt--items--provider_config))
- `setup_template_version` (String) The version of Anthropic's setup template whose IAM role names this storage was found to use at activation. Null if no version was recorded, as for storage not yet activated or not on S3.
- `status` (Attributes) (see [below for nested schema](#nestedatt--items--status))
- `updated_at` (String)
- `user_profile_id` (String) The user profile the storage is bound to, or null.

<a id="nestedatt--items--provider_config"></a>
### Nested Schema for `items.provider_config`

Read-Only:

- `aws` (Attributes) (see [below for nested schema](#nestedatt--items--provider_config--aws))
- `gcp` (Attributes) (see [below for nested schema](#nestedatt--items--provider_config--gcp))

<a id="nestedatt--items--provider_config--aws"></a>
### Nested Schema for `items.provider_config.aws`

Read-Only:

- `account_id` (String) 12-digit ID of the AWS account that owns the bucket.
- `bucket_name` (String) The bucket's name, without `s3://`.
- `region` (String) The bucket's AWS region.


<a id="nestedatt--items--provider_config--gcp"></a>
### Nested Schema for `items.provider_config.gcp`

Read-Only:

- `bucket_name` (String) The bucket's name, without `gs://`.
- `project_number` (String) Number of the Google Cloud project that holds the bucket.
- `region` (String) The bucket's Google Cloud region.



<a id="nestedatt--items--status"></a>
### Nested Schema for `items.status`

Read-Only:

- `active` (Attributes) (see [below for nested schema](#nestedatt--items--status--active))
- `available` (Attributes) (see [below for nested schema](#nestedatt--items--status--available))
- `draining` (Attributes) (see [below for nested schema](#nestedatt--items--status--draining))
- `pending_configuration` (Attributes) (see [below for nested schema](#nestedatt--items--status--pending_configuration))

<a id="nestedatt--items--status--active"></a>
### Nested Schema for `items.status.active`

Read-Only:

- `healthy` (Boolean) Whether the bucket passed its latest recorded check. It can stay `true` after the bucket stops working, so don't use it for monitoring.
- `last_checked_at` (String) When the bucket's latest recorded check ran, in RFC 3339.


<a id="nestedatt--items--status--available"></a>
### Nested Schema for `items.status.available`

Read-Only:

- `healthy` (Boolean) Whether the bucket passed its latest recorded check. It can stay `true` after the bucket stops working, so don't use it for monitoring.
- `last_checked_at` (String) When the bucket's latest recorded check ran, in RFC 3339.


<a id="nestedatt--items--status--draining"></a>
### Nested Schema for `items.status.draining`

Read-Only:

- `healthy` (Boolean) Whether the bucket passed its latest recorded check. It can stay `true` after the bucket stops working, so don't use it for monitoring.
- `last_checked_at` (String) When the bucket's latest recorded check ran, in RFC 3339.
- `removal_started` (Boolean) True once a delete has started removing this storage, which can't be undone. It then can't be attached, and another delete finishes the removal.


<a id="nestedatt--items--status--pending_configuration"></a>
### Nested Schema for `items.status.pending_configuration`
