---
# generated by https://github.com/hashicorp/terraform-plugin-docs
page_title: "anthropic_beta_memories Data Source - Anthropic"
subcategory: ""
description: |-
  
---

# anthropic_beta_memories (Data Source)





<!-- schema generated by tfplugindocs -->
## Schema

### Required

- `memory_store_id` (String) The ID of the memory store to list memories from (`memstore_...`).

### Optional

- `betas` (List of String) Values to send in the `anthropic-beta` header, in addition to `agent-memory-2026-07-22` (always sent) and the provider's `betas`.
- `depth` (Number) How far below `path_prefix` to list. Defaults to `0`, which lists every memory below the prefix.

Pass `1` to list only the direct children. Deeper memories are then grouped into `memory_prefix` items.
- `max_items` (Number) Maximum number of items to fetch. If unset or 0, all items are fetched.
- `path_prefix` (String) Return only memories whose path starts with this prefix, such as `/notes/`. This value appears in request URLs. Do not include secrets or personally identifiable information.

Omit it to list the whole store. The prefix must end with `/` and matches whole segments, so `/notes/` matches `/notes/todo.md` but not `/notes-archive/todo.md`.
- `view` (String) Whether each memory in the response includes `content`. Defaults to `basic`, which sets it to `null`.

With `full`, a page holds at most 20 items.
Available values: "basic", "full".

### Read-Only

- `items` (Attributes List) The items returned by the data source (see [below for nested schema](#nestedatt--items))

<a id="nestedatt--items"></a>
### Nested Schema for `items`

Read-Only:

- `content` (String) The memory's UTF-8 text content, or `null` when the response uses `view=basic`.

The maximum size is 100 kB (102,400 bytes).
- `content_sha256` (String) Lowercase hex SHA-256 digest of the UTF-8 `content` bytes (64 characters). The server applies no normalization, so clients can compute the same hash locally for staleness checks and as the value for a `content_sha256` precondition on update. Always populated, regardless of `view`.
- `content_size_bytes` (Number) The size of the memory's `content` in UTF-8 bytes. It is set regardless of `view`.
- `created_at` (String) When this memory was created, in RFC 3339 format.
- `id` (String) The unique ID of the memory (`mem_...`). It stays the same when the memory's path changes.

To retrieve, update, or delete the memory, pass this ID.
- `memory_store_id` (String) ID of the memory store this memory belongs to (a `memstore_...` value).
- `memory_version_id` (String) The ID of the memory version that holds the memory's current content (`memver_...`).

Memory versions don't have a flag that marks the latest one. Compare their IDs with this field instead.

See the [memory guide](https://platform.claude.com/docs/en/managed-agents/memory#audit-memory-changes) to learn more about memory versions.
- `path` (String) Hierarchical path of the memory within the store, e.g. `/projects/foo/notes.md`. Always starts with `/`. Paths are case-sensitive and unique within a store. Maximum 1,024 bytes.
- `type` (String) Available values: "memory", "memory_prefix".
- `updated_at` (String) When the memory was last changed, in RFC 3339.

To find out who made the change, look at `created_by` on the memory version that `memory_version_id` references.
