---
# generated by https://github.com/hashicorp/terraform-plugin-docs
page_title: "anthropic_beta_memory Data Source - Anthropic"
subcategory: ""
description: |-
  A text document at a path inside a memory store.
  content is null when the response uses view=basic. content_size_bytes and content_sha256 are always set, so you can detect changes without fetching the content. To retrieve, update, or delete a memory, pass its ID, which stays the same when its path changes.
  See the memory guide https://platform.claude.com/docs/en/managed-agents/memory#view-and-edit-memories to learn more about working with memories.
---

# anthropic_beta_memory (Data Source)

A text document at a path inside a memory store.

`content` is `null` when the response uses `view=basic`. `content_size_bytes` and `content_sha256` are always set, so you can detect changes without fetching the content. To retrieve, update, or delete a memory, pass its ID, which stays the same when its path changes.

See the [memory guide](https://platform.claude.com/docs/en/managed-agents/memory#view-and-edit-memories) to learn more about working with memories.



<!-- schema generated by tfplugindocs -->
## Schema

### Required

- `memory_store_id` (String) The ID of the memory store that holds the memory (`memstore_...`).

### Optional

- `betas` (List of String) Values to send in the `anthropic-beta` header, in addition to `agent-memory-2026-07-22` (always sent) and the provider's `betas`.
- `find_one_by` (Attributes) (see [below for nested schema](#nestedatt--find_one_by))
- `memory_id` (String) The ID of the memory to retrieve (`mem_...`).
- `view` (String) Whether a `memory` or `memory_version` in the response includes its `content`. Defaults to `full` on retrieve operations and to `basic` on list, create, and update operations.

With `full`, list operations return at most 20 items per page.
Available values: "basic", "full".

### Read-Only

- `content` (String) The memory's UTF-8 text content, or `null` when the response uses `view=basic`.

The maximum size is 100 kB (102,400 bytes).
- `content_sha256` (String) Lowercase hex SHA-256 digest of the UTF-8 `content` bytes (64 characters). The server applies no normalization, so clients can compute the same hash locally for staleness checks and as the value for a `content_sha256` precondition on update. Always populated, regardless of `view`.
- `content_size_bytes` (Number) The size of the memory's `content` in UTF-8 bytes. It is set regardless of `view`.
- `created_at` (String) When this memory was created, in RFC 3339 format.
- `id` (String) The ID of the memory to retrieve (`mem_...`).
- `memory_version_id` (String) The ID of the memory version that holds the memory's current content (`memver_...`).

Memory versions don't have a flag that marks the latest one. Compare their IDs with this field instead.

See the [memory guide](https://platform.claude.com/docs/en/managed-agents/memory#audit-memory-changes) to learn more about memory versions.
- `path` (String) Hierarchical path of the memory within the store, e.g. `/projects/foo/notes.md`. Always starts with `/`. Paths are case-sensitive and unique within a store. Maximum 1,024 bytes.
- `updated_at` (String) When the memory was last changed, in RFC 3339.

To find out who made the change, look at `created_by` on the memory version that `memory_version_id` references.

<a id="nestedatt--find_one_by"></a>
### Nested Schema for `find_one_by`

Optional:

- `depth` (Number) How far below `path_prefix` to list. Defaults to `0`, which lists every memory below the prefix.

Pass `1` to list only the direct children. Deeper memories are then grouped into `memory_prefix` items.
- `path_prefix` (String) Return only memories whose path starts with this prefix, such as `/notes/`. This value appears in request URLs. Do not include secrets or personally identifiable information.

Omit it to list the whole store. The prefix must end with `/` and matches whole segments, so `/notes/` matches `/notes/todo.md` but not `/notes-archive/todo.md`.
- `view` (String) Whether each memory in the response includes `content`. Defaults to `basic`, which sets it to `null`.

With `full`, a page holds at most 20 items.
Available values: "basic", "full".
