---
# generated by https://github.com/hashicorp/terraform-plugin-docs
page_title: "anthropic_beta_memory_store Data Source - Anthropic"
subcategory: ""
description: |-
  A memory_store: a named container for agent memories, scoped to a workspace. Attach a store to a session via resources[] to mount it as a directory the agent can read and write.
---

# anthropic_beta_memory_store (Data Source)

A `memory_store`: a named container for agent memories, scoped to a workspace. Attach a store to a session via `resources[]` to mount it as a directory the agent can read and write.



<!-- schema generated by tfplugindocs -->
## Schema

### Required

- `memory_store_id` (String) The ID of the memory store to retrieve (`memstore_...`).

### Optional

- `betas` (List of String) Values to send in the `anthropic-beta` header, in addition to `agent-memory-2026-07-22` (always sent) and the provider's `betas`.

### Read-Only

- `archived_at` (String) When the memory store was archived, in RFC 3339, or `null` if it hasn't been.

Archiving can't be undone. An archived store can't be attached to new sessions. You can't create or update its memories or update the store. You can still read and delete its memories, redact their versions, and delete the store.

See the [memory guide](https://platform.claude.com/docs/en/managed-agents/memory#archive-a-store) to learn more about archiving.
- `created_at` (String) When the memory store was created, in RFC 3339.
- `description` (String) Free-text description of what the store contains, up to 1,024 characters. Included in the agent's system prompt when the store is attached, so word it to be useful to the agent. Empty string when unset.
- `id` (String) The ID of the memory store to retrieve (`memstore_...`).
- `metadata` (Map of String) Key-value pairs for your own use, such as the end user that the store belongs to.

A store has at most 16 pairs. Keys are 1 to 64 characters long and values at most 512 characters. You can't filter lists by metadata.
- `name` (String) Human-readable name for the store. 1–255 characters. The store's mount-path slug under `/mnt/memory/` is derived from this name.
- `updated_at` (String) When the memory store was last changed, in RFC 3339.

Changing its `name`, `description`, or `metadata` updates it. Archiving the store does too. Changes to the store's memories don't.
