---
# generated by https://github.com/hashicorp/terraform-plugin-docs
page_title: "anthropic_beta_memory_stores Data Source - Anthropic"
subcategory: ""
description: |-
  
---

# anthropic_beta_memory_stores (Data Source)





<!-- schema generated by tfplugindocs -->
## Schema

### Optional

- `betas` (List of String) Values to send in the `anthropic-beta` header, in addition to `agent-memory-2026-07-22` (always sent) and the provider's `betas`.
- `created_at_gte` (String) Return only memory stores created at or after this time (inclusive).
- `created_at_lte` (String) Return only memory stores created at or before this time (inclusive).
- `include_archived` (Boolean) When `true`, archived stores are included in the results. Defaults to `false` (archived stores are excluded).
- `max_items` (Number) Maximum number of items to fetch. If unset or 0, all items are fetched.

### Read-Only

- `items` (Attributes List) The items returned by the data source (see [below for nested schema](#nestedatt--items))

<a id="nestedatt--items"></a>
### Nested Schema for `items`

Read-Only:

- `archived_at` (String) When the memory store was archived, in RFC 3339, or `null` if it hasn't been.

Archiving can't be undone. An archived store can't be attached to new sessions. You can't create or update its memories or update the store. You can still read and delete its memories, redact their versions, and delete the store.

See the [memory guide](https://platform.claude.com/docs/en/managed-agents/memory#archive-a-store) to learn more about archiving.
- `created_at` (String) When the memory store was created, in RFC 3339.
- `description` (String) Free-text description of what the store contains, up to 1,024 characters. Included in the agent's system prompt when the store is attached, so word it to be useful to the agent. Empty string when unset.
- `id` (String) The unique ID of the memory store (`memstore_...`). Use it to attach the store to a session.
- `metadata` (Map of String) Key-value pairs for your own use, such as the end user that the store belongs to.

A store has at most 16 pairs. Keys are 1 to 64 characters long and values at most 512 characters. You can't filter lists by metadata.
- `name` (String) Human-readable name for the store. 1–255 characters. The store's mount-path slug under `/mnt/memory/` is derived from this name.
- `updated_at` (String) When the memory store was last changed, in RFC 3339.

Changing its `name`, `description`, or `metadata` updates it. Archiving the store does too. Changes to the store's memories don't.
