---
# generated by https://github.com/hashicorp/terraform-plugin-docs
page_title: "anthropic_beta_organization_webhook Data Source - Anthropic"
subcategory: ""
description: |-
  A webhook endpoint that belongs to the organization rather than to one of its workspaces: an HTTPS URL that receives a signed request for each event it subscribes to.
  It needs an organization-level credential. The API returns a 404 if Anthropic has not enabled the feature for your organization, or if the org:admin token is tied to a workspace other than the default one.
  The signing secret is not an attribute, so Terraform does not store it. After the endpoint is created, regenerate the secret with the API (POST /v1/organizations/webhooks/{webhook_endpoint_id}/regenerate_signing_secret, with the resource's id) and store the value it returns. Deliveries can start as soon as the endpoint is created, so the receiver cannot verify them until the secret is regenerated and stored. A replacement creates a new endpoint with a new secret, so regenerate the secret again after one.
---

# anthropic_beta_organization_webhook (Data Source)

A webhook endpoint that belongs to the organization rather than to one of its workspaces: an HTTPS URL that receives a signed request for each event it subscribes to.

It needs an organization-level credential. The API returns a 404 if Anthropic has not enabled the feature for your organization, or if the `org:admin` token is tied to a workspace other than the default one.

The signing secret is not an attribute, so Terraform does not store it. After the endpoint is created, regenerate the secret with the API (`POST /v1/organizations/webhooks/{webhook_endpoint_id}/regenerate_signing_secret`, with the resource's `id`) and store the value it returns. Deliveries can start as soon as the endpoint is created, so the receiver cannot verify them until the secret is regenerated and stored. A replacement creates a new endpoint with a new secret, so regenerate the secret again after one.



<!-- schema generated by tfplugindocs -->
## Schema

### Required

- `webhook_endpoint_id` (String) ID of the webhook endpoint.

### Optional

- `betas` (List of String) Values to send in the `anthropic-beta` header, in addition to `webhooks-2026-10-07` (always sent) and the provider's `betas`.

### Read-Only

- `created_at` (String) When the endpoint was created, in RFC 3339 format.
- `description` (String) Notes about the endpoint. An empty string when none were given.
- `disabled_reason` (String) Why Anthropic disabled the endpoint automatically. An empty string when the endpoint is enabled, or when you disabled it.
- `enabled_events` (Set of String) The event types delivered to the endpoint.
- `id` (String) ID of the webhook endpoint.
- `name` (String) A short label for the endpoint. An empty string when none was given.
- `state` (String) Whether deliveries are sent to the endpoint.

Terraform does not change `state`. To disable an endpoint, or to enable it again after the API disables it (`disabled_reason` says why), use the API.
Available values: "disabled", "enabled".
- `updated_at` (String) When the endpoint was last changed, in RFC 3339 format.
- `url` (String, Sensitive) The HTTPS URL that deliveries are sent to.
