---
# generated by https://github.com/hashicorp/terraform-plugin-docs
page_title: "anthropic_beta_organization_webhooks Data Source - Anthropic"
subcategory: ""
description: |-
  
---

# anthropic_beta_organization_webhooks (Data Source)





<!-- schema generated by tfplugindocs -->
## Schema

### Optional

- `betas` (List of String) Values to send in the `anthropic-beta` header, in addition to `webhooks-2026-10-07` (always sent) and the provider's `betas`.
- `max_items` (Number) Maximum number of items to fetch. If unset or 0, all items are fetched.
- `order` (String) Sort order by `created_at`. Defaults to `desc`, newest first.
Available values: "asc", "desc".

### Read-Only

- `items` (Attributes List) The items returned by the data source (see [below for nested schema](#nestedatt--items))

<a id="nestedatt--items"></a>
### Nested Schema for `items`

Read-Only:

- `created_at` (String) When the endpoint was created, in RFC 3339 format.
- `description` (String) Notes about the endpoint. An empty string when none were given.
- `disabled_reason` (String) Why Anthropic disabled the endpoint automatically. An empty string when the endpoint is enabled, or when you disabled it.
- `enabled_events` (Set of String) The event types delivered to the endpoint.
- `id` (String) ID of the webhook endpoint.
- `name` (String) A short label for the endpoint. An empty string when none was given.
- `state` (String) Whether deliveries are sent to the endpoint.

Terraform does not change `state`. To disable an endpoint, or to enable it again after the API disables it (`disabled_reason` says why), use the API.
Available values: "disabled", "enabled".
- `updated_at` (String) When the endpoint was last changed, in RFC 3339 format.
- `url` (String, Sensitive) The HTTPS URL that deliveries are sent to.
