---
# generated by https://github.com/hashicorp/terraform-plugin-docs
page_title: "anthropic_beta_plugin_marketplace Data Source - Anthropic"
subcategory: ""
description: |-
  
---

# anthropic_beta_plugin_marketplace (Data Source)





<!-- schema generated by tfplugindocs -->
## Schema

### Required

- `marketplace_id` (String) ID of the plugin marketplace (prefixed `marketplace_`).

### Optional

- `betas` (List of String) Values to send in the `anthropic-beta` header, in addition to the provider's `betas`.
- `organization_id` (String) For a `read:org_audit` or `read:compliance_org_data` key created for all of a parent organization's linked organizations: a child organization of that parent to read instead of the organization the key was created in, given as the organization's UUID or its `org_`-prefixed ID. A value that is neither returns a 400; an organization that is not a child of the key's parent, or where the Plugins API is not available, returns a 404. Any other key may pass only its own organization's ID here; another organization returns a 404. A key with no organization of its own must always pass `organization_id`.

### Read-Only

- `created_at` (String) RFC 3339.
- `default_installation_preference` (String) Organization plugin marketplace: the organization-wide setting every Plugin in it with no setting of its own gets. Null for a member's personal plugin marketplace. One of `required`, `auto_install`, `available`, `not_available`; a value this API does not yet name is returned as stored.
Available values: "auto_install", "available", "not_available", "required".
- `id` (String) ID of the plugin marketplace (prefixed `marketplace_`).
- `last_sync_ended_at` (String) RFC 3339. When the most recent synchronization attempt to finish did so, whatever its outcome; for a repository plugin marketplace no synchronization has run on yet, when it was created. Null for a plugin marketplace that is not synchronized from a repository.
- `last_sync_read_sha` (String) The commit the last synchronization attempt that reached the repository read, whether or not its content was then accepted (see `sync_status`); an attempt that ends `failed_auth` or `failed_transient` leaves it unchanged. Null until an attempt has first read the repository, and for a plugin marketplace that is not synchronized from a repository.
- `name` (String) Fixed for the plugin marketplace's lifetime.
- `owner` (Attributes) The organization, or the member whose personal plugin marketplace it is. (see [below for nested schema](#nestedatt--owner))
- `source` (String) Where the plugin marketplace's Plugins come from: `manual` when they are uploaded; `github`, `gitlab` or `public_git` when they are synchronized from the Git repository the owner connected, into which nothing can be uploaded; `directory` is Anthropic's own catalog, which this API does not list. A value this API does not yet name is returned as stored.
Available values: "directory", "github", "gitlab", "manual", "public_git".
- `sync_status` (String) Outcome of the plugin marketplace's most recent synchronization: one of `success`, `in_progress`, `failed_content`, `failed_transient`, `failed_auth`, `failed_limits`; a value this API does not yet name is returned as stored. Null until a synchronization is first attempted — so always for a `manual` plugin marketplace.
Available values: "failed_auth", "failed_content", "failed_limits", "failed_transient", "in_progress", "success".

<a id="nestedatt--owner"></a>
### Nested Schema for `owner`

Read-Only:

- `organization` (Attributes) The Plugin lives in a plugin marketplace the organization owns. (see [below for nested schema](#nestedatt--owner--organization))
- `user` (Attributes) The Plugin lives in one member's personal plugin marketplace. (see [below for nested schema](#nestedatt--owner--user))

<a id="nestedatt--owner--organization"></a>
### Nested Schema for `owner.organization`


<a id="nestedatt--owner--user"></a>
### Nested Schema for `owner.user`

Read-Only:

- `user_id` (String) The member's User ID.
