---
# generated by https://github.com/hashicorp/terraform-plugin-docs
page_title: "anthropic_beta_plugin_marketplaces Data Source - Anthropic"
subcategory: ""
description: |-
  
---

# anthropic_beta_plugin_marketplaces (Data Source)





<!-- schema generated by tfplugindocs -->
## Schema

### Optional

- `betas` (List of String) Values to send in the `anthropic-beta` header, in addition to the provider's `betas`.
- `max_items` (Number) Maximum number of items to fetch. If unset or 0, all items are fetched.
- `organization_id` (String) For a `read:org_audit` or `read:compliance_org_data` key created for all of a parent organization's linked organizations: a child organization of that parent to read instead of the organization the key was created in, given as the organization's UUID or its `org_`-prefixed ID. A value that is neither returns a 400; an organization that is not a child of the key's parent, or where the Plugins API is not available, returns a 404. Any other key may pass only its own organization's ID here; another organization returns a 404. A key with no organization of its own must always pass `organization_id`.
- `owner_type` (String) `organization` for the organization's plugin marketplaces, `user` for members' personal plugin marketplaces.
Available values: "organization", "user".
- `source` (String) Only plugin marketplaces with this `source`: `manual` for those whose Plugins are uploaded; `github`, `gitlab` or `public_git` for those synchronized from a Git repository. `directory` (Anthropic's catalog) is never listed here.
Available values: "directory", "github", "gitlab", "manual", "public_git".

### Read-Only

- `items` (Attributes List) The items returned by the data source (see [below for nested schema](#nestedatt--items))

<a id="nestedatt--items"></a>
### Nested Schema for `items`

Read-Only:

- `created_at` (String) RFC 3339.
- `default_installation_preference` (String) Organization plugin marketplace: the organization-wide setting every Plugin in it with no setting of its own gets. Null for a member's personal plugin marketplace. One of `required`, `auto_install`, `available`, `not_available`; a value this API does not yet name is returned as stored.
Available values: "auto_install", "available", "not_available", "required".
- `id` (String) The plugin marketplace's ID, prefixed `marketplace_`.
- `last_sync_ended_at` (String) RFC 3339. When the most recent synchronization attempt to finish did so, whatever its outcome; for a repository plugin marketplace no synchronization has run on yet, when it was created. Null for a plugin marketplace that is not synchronized from a repository.
- `last_sync_read_sha` (String) The commit the last synchronization attempt that reached the repository read, whether or not its content was then accepted (see `sync_status`); an attempt that ends `failed_auth` or `failed_transient` leaves it unchanged. Null until an attempt has first read the repository, and for a plugin marketplace that is not synchronized from a repository.
- `name` (String) Fixed for the plugin marketplace's lifetime.
- `owner` (Attributes) The organization, or the member whose personal plugin marketplace it is. (see [below for nested schema](#nestedatt--items--owner))
- `source` (String) Where the plugin marketplace's Plugins come from: `manual` when they are uploaded; `github`, `gitlab` or `public_git` when they are synchronized from the Git repository the owner connected, into which nothing can be uploaded; `directory` is Anthropic's own catalog, which this API does not list. A value this API does not yet name is returned as stored.
Available values: "directory", "github", "gitlab", "manual", "public_git".
- `sync_status` (String) Outcome of the plugin marketplace's most recent synchronization: one of `success`, `in_progress`, `failed_content`, `failed_transient`, `failed_auth`, `failed_limits`; a value this API does not yet name is returned as stored. Null until a synchronization is first attempted — so always for a `manual` plugin marketplace.
Available values: "failed_auth", "failed_content", "failed_limits", "failed_transient", "in_progress", "success".

<a id="nestedatt--items--owner"></a>
### Nested Schema for `items.owner`

Read-Only:

- `organization` (Attributes) The Plugin lives in a plugin marketplace the organization owns. (see [below for nested schema](#nestedatt--items--owner--organization))
- `user` (Attributes) The Plugin lives in one member's personal plugin marketplace. (see [below for nested schema](#nestedatt--items--owner--user))

<a id="nestedatt--items--owner--organization"></a>
### Nested Schema for `items.owner.organization`


<a id="nestedatt--items--owner--user"></a>
### Nested Schema for `items.owner.user`

Read-Only:

- `user_id` (String) The member's User ID.
