---
# generated by https://github.com/hashicorp/terraform-plugin-docs
page_title: "anthropic_beta_rbac_group Data Source - Anthropic"
subcategory: ""
description: |-
  
---

# anthropic_beta_rbac_group (Data Source)





<!-- schema generated by tfplugindocs -->
## Schema

### Required

- `rbac_group_id` (String) ID of the RBAC Group.

### Read-Only

- `created_at` (String) RFC 3339 timestamp of when the RBAC Group was created.
- `id` (String) ID of the RBAC Group.
- `name` (String) Name of the RBAC Group. Not uniqueness-enforced.
- `role_ids` (List of String) RBAC Role IDs attached to this RBAC Group. Role attachment is managed in the admin settings and is read-only on this API. `null` means role data was temporarily unavailable — retry to distinguish from an empty list.
- `source_type` (String) How the RBAC Group was created: `"direct"` for groups created directly (for example, in the organization's admin settings), `"scim"` for groups provisioned by the identity provider.
Available values: "direct", "scim".
- `updated_at` (String) RFC 3339 timestamp of when the RBAC Group was last updated.
