---
# generated by https://github.com/hashicorp/terraform-plugin-docs
page_title: "anthropic_beta_rbac_groups Data Source - Anthropic"
subcategory: ""
description: |-
  
---

# anthropic_beta_rbac_groups (Data Source)





<!-- schema generated by tfplugindocs -->
## Schema

### Optional

- `max_items` (Number) Maximum number of items to fetch. If unset or 0, all items are fetched.

### Read-Only

- `items` (Attributes List) The items returned by the data source (see [below for nested schema](#nestedatt--items))

<a id="nestedatt--items"></a>
### Nested Schema for `items`

Read-Only:

- `created_at` (String) RFC 3339 timestamp of when the RBAC Group was created.
- `id` (String) ID of the RBAC Group.
- `name` (String) Name of the RBAC Group. Not uniqueness-enforced.
- `role_ids` (List of String) RBAC Role IDs attached to this RBAC Group. Role attachment is managed in the admin settings and is read-only on this API. `null` means role data was temporarily unavailable — retry to distinguish from an empty list.
- `source_type` (String) How the RBAC Group was created: `"direct"` for groups created directly (for example, in the organization's admin settings), `"scim"` for groups provisioned by the identity provider.
Available values: "direct", "scim".
- `updated_at` (String) RFC 3339 timestamp of when the RBAC Group was last updated.
