---
# generated by https://github.com/hashicorp/terraform-plugin-docs
page_title: "anthropic_beta_rbac_role Data Source - Anthropic"
subcategory: ""
description: |-
  
---

# anthropic_beta_rbac_role (Data Source)





<!-- schema generated by tfplugindocs -->
## Schema

### Required

- `rbac_role_id` (String) ID of the RBAC Role.

### Read-Only

- `created_at` (String) RFC 3339 datetime string indicating when the RBAC Role was created.
- `display_name` (String) Name of the RBAC Role. For a built-in role, this is Anthropic's name for the access that the role grants. Anthropic may change this name, so to keep a lasting reference to a role, store its `id`.
- `id` (String) ID of the RBAC Role.
- `source` (Attributes) Whether the RBAC Role is built-in or custom. More values of `type` may be added, so do not treat every role that is not `built_in` as `custom`. (see [below for nested schema](#nestedatt--source))
- `updated_at` (String) RFC 3339 datetime string indicating when the RBAC Role was last updated.

<a id="nestedatt--source"></a>
### Nested Schema for `source`

Read-Only:

- `built_in` (Attributes) Anthropic provisions the RBAC Role, and the organization's administrators cannot change or delete it. (see [below for nested schema](#nestedatt--source--built_in))
- `custom` (Attributes) The organization's administrators can change and delete the RBAC Role. (see [below for nested schema](#nestedatt--source--custom))

<a id="nestedatt--source--built_in"></a>
### Nested Schema for `source.built_in`


<a id="nestedatt--source--custom"></a>
### Nested Schema for `source.custom`
