---
# generated by https://github.com/hashicorp/terraform-plugin-docs
page_title: "anthropic_beta_rbac_role_permissions Data Source - Anthropic"
subcategory: ""
description: |-
  
---

# anthropic_beta_rbac_role_permissions (Data Source)





<!-- schema generated by tfplugindocs -->
## Schema

### Required

- `rbac_role_id` (String) ID of the RBAC Role.

### Optional

- `max_items` (Number) Maximum number of items to fetch. If unset or 0, all items are fetched.

### Read-Only

- `items` (Attributes List) The items returned by the data source (see [below for nested schema](#nestedatt--items))

<a id="nestedatt--items"></a>
### Nested Schema for `items`

Read-Only:

- `action` (String) Action the permission grants on the resource.

The vocabulary follows the resource: an `organization` grant carries a
product-feature entitlement (for example `chat`), an admin-panel
permission entitlement (`permission_*`), or a blanket capability-access
mode — `capability_access_all` grants every product-feature entitlement
except `inference_hooks_inspection`, which a role holds only through its
own row, and `capability_access_all_ga` grants the subset of those for
stable features as it stands at permission-check time; neither mode grants
model-access entitlements. A consumer enumerating a role's per-feature grants should
treat a blanket row as granting every product-feature entitlement it
covers, or it will under-report the role's effective access. A `connector_tool` grant carries
a tool-access action (`use` or `always_allow`); a `connector_scope` grant
carries the scope action `grant` (the role may receive the named OAuth
scope when tokens are minted for the connector); `connector` and
`all_connectors` grants carry a tool-access action, the scope action, or
an authentication-method action (`interactive` or `managed`).
- `resource` (Attributes) What the permission applies to.

A tagged union: `type` names the kind of resource and determines which
identifier fields are present. (see [below for nested schema](#nestedatt--items--resource))

<a id="nestedatt--items--resource"></a>
### Nested Schema for `items.resource`

Read-Only:

- `all_connectors` (Attributes) Kind of resource the permission applies to. (see [below for nested schema](#nestedatt--items--resource--all_connectors))
- `connector` (Attributes) Kind of resource the permission applies to. (see [below for nested schema](#nestedatt--items--resource--connector))
- `connector_scope` (Attributes) Kind of resource the permission applies to. (see [below for nested schema](#nestedatt--items--resource--connector_scope))
- `connector_tool` (Attributes) Kind of resource the permission applies to. (see [below for nested schema](#nestedatt--items--resource--connector_tool))
- `organization` (Attributes) Kind of resource the permission applies to. (see [below for nested schema](#nestedatt--items--resource--organization))

<a id="nestedatt--items--resource--all_connectors"></a>
### Nested Schema for `items.resource.all_connectors`


<a id="nestedatt--items--resource--connector"></a>
### Nested Schema for `items.resource.connector`

Read-Only:

- `connector_id` (String) ID of the connector the permission applies to.


<a id="nestedatt--items--resource--connector_scope"></a>
### Nested Schema for `items.resource.connector_scope`

Read-Only:

- `connector_id` (String) ID of the connector the permission applies to.
- `scope` (String) OAuth scope the permission names — the role may receive this scope when
tokens are minted for the connector.

Subject to the same encoding rule as `tool_name`: a scope containing
characters outside `[a-zA-Z0-9_-]` (or colliding with a reserved form)
appears server-encoded in a stable `{prefix}_{32-hex}` form. OAuth
scopes routinely contain `:` and `/`, so most appear encoded.


<a id="nestedatt--items--resource--connector_tool"></a>
### Nested Schema for `items.resource.connector_tool`

Read-Only:

- `connector_id` (String) ID of the connector the permission applies to.
- `tool_name` (String) Published name of the connector tool the permission applies to.

When the published name contains characters outside `[a-zA-Z0-9_-]` (or
collides with a reserved form), it is server-encoded into a stable
`{prefix}_{32-hex}` form — a shortened readable prefix of the name plus
a hash — from which the published name is not recoverable.


<a id="nestedatt--items--resource--organization"></a>
### Nested Schema for `items.resource.organization`

Read-Only:

- `organization_id` (String) UUID of the organization the permission applies to.
