---
# generated by https://github.com/hashicorp/terraform-plugin-docs
page_title: "anthropic_beta_rbac_roles Data Source - Anthropic"
subcategory: ""
description: |-
  
---

# anthropic_beta_rbac_roles (Data Source)





<!-- schema generated by tfplugindocs -->
## Schema

### Optional

- `max_items` (Number) Maximum number of items to fetch. If unset or 0, all items are fetched.

### Read-Only

- `items` (Attributes List) The items returned by the data source (see [below for nested schema](#nestedatt--items))

<a id="nestedatt--items"></a>
### Nested Schema for `items`

Read-Only:

- `created_at` (String) RFC 3339 datetime string indicating when the RBAC Role was created.
- `display_name` (String) Name of the RBAC Role. For a built-in role, this is Anthropic's name for the access that the role grants. Anthropic may change this name, so to keep a lasting reference to a role, store its `id`.
- `id` (String) ID of the RBAC Role.
- `source` (Attributes) Whether the RBAC Role is built-in or custom. More values of `type` may be added, so do not treat every role that is not `built_in` as `custom`. (see [below for nested schema](#nestedatt--items--source))
- `updated_at` (String) RFC 3339 datetime string indicating when the RBAC Role was last updated.

<a id="nestedatt--items--source"></a>
### Nested Schema for `items.source`

Read-Only:

- `built_in` (Attributes) Anthropic provisions the RBAC Role, and the organization's administrators cannot change or delete it. (see [below for nested schema](#nestedatt--items--source--built_in))
- `custom` (Attributes) The organization's administrators can change and delete the RBAC Role. (see [below for nested schema](#nestedatt--items--source--custom))

<a id="nestedatt--items--source--built_in"></a>
### Nested Schema for `items.source.built_in`


<a id="nestedatt--items--source--custom"></a>
### Nested Schema for `items.source.custom`
