---
# generated by https://github.com/hashicorp/terraform-plugin-docs
page_title: "anthropic_beta_skill Data Source - Anthropic"
subcategory: ""
description: |-
  
---

# anthropic_beta_skill (Data Source)





<!-- schema generated by tfplugindocs -->
## Schema

### Optional

- `betas` (List of String) Values to send in the `anthropic-beta` header, in addition to the provider's `betas`.
- `find_one_by` (Attributes) (see [below for nested schema](#nestedatt--find_one_by))
- `skill_id` (String) Unique identifier for the skill.

The format and length of IDs may change over time.

### Read-Only

- `created_at` (String) ISO 8601 timestamp of when the skill was created.
- `display_name` (String) Human-readable, single-line label for the Skill. Maximum 255 characters.
Always set: derived from the SKILL.md frontmatter `name` when omitted at
creation. Not unique.
- `id` (String) Unique identifier for the skill.

The format and length of IDs may change over time.
- `latest_version_id` (String) ID of the newest Skill Version — what `latest` references resolve to. Always set: a Skill holds at least one version.
- `source` (Attributes) Where the Skill comes from.

Possible values:
* `"custom"`: authored by the platform user; private to their workspace
* `"anthropic"`: published by Anthropic; shared and read-only
* `"anthropic_example"`: Anthropic-published sample Skill
* `"plugin"`: resolved from an installed plugin (see [below for nested schema](#nestedatt--source))
- `updated_at` (String) ISO 8601 timestamp of when the skill was last updated.

<a id="nestedatt--find_one_by"></a>
### Nested Schema for `find_one_by`

Optional:

- `source` (String) Filter skills by source.

If provided, only skills from the specified source will be returned:
* `"custom"`: only return user-created skills
* `"anthropic"`: only return Anthropic-created skills


<a id="nestedatt--source"></a>
### Nested Schema for `source`

Read-Only:

- `type` (String) Where the Skill comes from.

Possible values:
* `"custom"`: authored by the platform user; private to their workspace
* `"anthropic"`: published by Anthropic; shared and read-only
* `"anthropic_example"`: Anthropic-published sample Skill
* `"plugin"`: resolved from an installed plugin
Available values: "custom", "anthropic", "anthropic_example", "plugin".
