---
# generated by https://github.com/hashicorp/terraform-plugin-docs
page_title: "anthropic_beta_skills Data Source - Anthropic"
subcategory: ""
description: |-
  
---

# anthropic_beta_skills (Data Source)





<!-- schema generated by tfplugindocs -->
## Schema

### Optional

- `betas` (List of String) Values to send in the `anthropic-beta` header, in addition to the provider's `betas`.
- `max_items` (Number) Maximum number of items to fetch. If unset or 0, all items are fetched.
- `source` (String) Filter skills by source.

If provided, only skills from the specified source will be returned:
* `"custom"`: only return user-created skills
* `"anthropic"`: only return Anthropic-created skills

### Read-Only

- `items` (Attributes List) The items returned by the data source (see [below for nested schema](#nestedatt--items))

<a id="nestedatt--items"></a>
### Nested Schema for `items`

Read-Only:

- `created_at` (String) ISO 8601 timestamp of when the skill was created.
- `display_name` (String) Human-readable, single-line label for the Skill. Maximum 255 characters.
Always set: derived from the SKILL.md frontmatter `name` when omitted at
creation. Not unique.
- `id` (String) Unique identifier for the skill.

The format and length of IDs may change over time.
- `latest_version_id` (String) ID of the newest Skill Version — what `latest` references resolve to. Always set: a Skill holds at least one version.
- `source` (Attributes) Where the Skill comes from.

Possible values:
* `"custom"`: authored by the platform user; private to their workspace
* `"anthropic"`: published by Anthropic; shared and read-only
* `"anthropic_example"`: Anthropic-published sample Skill
* `"plugin"`: resolved from an installed plugin (see [below for nested schema](#nestedatt--items--source))
- `updated_at` (String) ISO 8601 timestamp of when the skill was last updated.

<a id="nestedatt--items--source"></a>
### Nested Schema for `items.source`

Read-Only:

- `type` (String) Where the Skill comes from.

Possible values:
* `"custom"`: authored by the platform user; private to their workspace
* `"anthropic"`: published by Anthropic; shared and read-only
* `"anthropic_example"`: Anthropic-published sample Skill
* `"plugin"`: resolved from an installed plugin
Available values: "custom", "anthropic", "anthropic_example", "plugin".
