---
# generated by https://github.com/hashicorp/terraform-plugin-docs
page_title: "anthropic_beta_telemetry_destination Data Source - Anthropic"
subcategory: ""
description: |-
  An OpenTelemetry destination: an OTLP/HTTP endpoint, the request headers sent with every delivery to it, what the exported spans contain, and which workspaces it covers. A destination belongs to an organization. A workspace's spans go to every enabled destination that covers it.
---

# anthropic_beta_telemetry_destination (Data Source)

An OpenTelemetry destination: an OTLP/HTTP endpoint, the request headers sent with every delivery to it, what the exported spans contain, and which workspaces it covers. A destination belongs to an organization. A workspace's spans go to every enabled destination that covers it.



<!-- schema generated by tfplugindocs -->
## Schema

### Required

- `destination_id` (String) ID of the destination (`tdst_...`).

### Optional

- `betas` (List of String) Values to send in the `anthropic-beta` header, in addition to the provider's `betas`.

### Read-Only

- `created_at` (String) Time the destination was created.
- `delivery_health` (Attributes) The most recent delivery results for this destination. (see [below for nested schema](#nestedatt--delivery_health))
- `display_name` (String) Human-readable name for the destination. Null when none was set.
- `endpoint_url` (String) The base URL of the destination's OTLP/HTTP endpoint, exactly as registered.

The API appends the per-signal path, such as `/v1/traces`, on delivery, unless `traces.endpoint_url` is set.
- `header_names` (List of String) Names of the registered request headers. Header values are write-only and are never returned.
- `id` (String) ID of the destination (`tdst_...`).
- `state` (Attributes) Whether the destination receives deliveries.

Terraform does not change `state`. To enable a destination again after the API disables it, use the Console or the API. `terraform apply -replace` also gives an enabled destination, but it deletes the old one first, so export stops if the API refuses the new one. (see [below for nested schema](#nestedatt--state))
- `traces` (Attributes) The destination's settings for the traces it receives. (see [below for nested schema](#nestedatt--traces))
- `updated_at` (String) Time of the last change to the destination's configuration or state. Changes to `delivery_health` don't change it.

An update that sets a header value always changes it, even when the value is the same as before. Adding or removing a single workspace on the destination's list doesn't change it. An update that changes the list does.
- `workspaces` (Attributes) Which of the organization's workspaces the destination covers. (see [below for nested schema](#nestedatt--workspaces))

<a id="nestedatt--delivery_health"></a>
### Nested Schema for `delivery_health`

Read-Only:

- `traces` (Attributes) The most recent results of the deliveries of spans to this destination. (see [below for nested schema](#nestedatt--delivery_health--traces))

<a id="nestedatt--delivery_health--traces"></a>
### Nested Schema for `delivery_health.traces`

Read-Only:

- `last_error` (String) A message that describes the most recent failed delivery to the destination, or `null` if no delivery has failed yet.

Examples are `temporary DNS failure`, `TLS failure`, `timeout`, `connection failure`, `invalid address`, `HTTP error (status 503)`, and `redirect (status 301)`. The message is `invalid address` both for a hostname that doesn't exist and for an address that isn't publicly routable. It never contains the endpoint's response body, a header value, a network address, or TLS details.

`last_error` and `last_error_at` always change together. A later successful delivery doesn't clear them. If `last_success_at` is later than `last_error_at`, a delivery has succeeded since this failure.

See the [OpenTelemetry export guide](https://platform.claude.com/docs/en/manage-claude/opentelemetry/api#delivery-errors) to learn the likely cause of each error.
- `last_error_at` (String) Time of the failure that `last_error` describes. Changes together with `last_error`. Null until a delivery first fails.
- `last_success_at` (String) Time of the most recent successful delivery to the destination, or `null` if no delivery has succeeded yet.



<a id="nestedatt--state"></a>
### Nested Schema for `state`

Read-Only:

- `disabled` (Attributes) (see [below for nested schema](#nestedatt--state--disabled))
- `enabled` (Attributes) (see [below for nested schema](#nestedatt--state--enabled))

<a id="nestedatt--state--disabled"></a>
### Nested Schema for `state.disabled`

Read-Only:

- `reason` (Attributes) Whether a caller or the API disabled the destination and, when the API did, why. Read-only. (see [below for nested schema](#nestedatt--state--disabled--reason))

<a id="nestedatt--state--disabled--reason"></a>
### Nested Schema for `state.disabled.reason`

Read-Only:

- `caller` (Attributes) (see [below for nested schema](#nestedatt--state--disabled--reason--caller))
- `invalid_address` (Attributes) (see [below for nested schema](#nestedatt--state--disabled--reason--invalid_address))
- `redirect` (Attributes) (see [below for nested schema](#nestedatt--state--disabled--reason--redirect))
- `sustained_failure` (Attributes) (see [below for nested schema](#nestedatt--state--disabled--reason--sustained_failure))

<a id="nestedatt--state--disabled--reason--caller"></a>
### Nested Schema for `state.disabled.reason.caller`


<a id="nestedatt--state--disabled--reason--invalid_address"></a>
### Nested Schema for `state.disabled.reason.invalid_address`


<a id="nestedatt--state--disabled--reason--redirect"></a>
### Nested Schema for `state.disabled.reason.redirect`


<a id="nestedatt--state--disabled--reason--sustained_failure"></a>
### Nested Schema for `state.disabled.reason.sustained_failure`




<a id="nestedatt--state--enabled"></a>
### Nested Schema for `state.enabled`



<a id="nestedatt--traces"></a>
### Nested Schema for `traces`

Read-Only:

- `content_mode` (String) What the exported spans contain.
Available values: "metadata_only", "content".
- `enabled` (Boolean) Whether the destination receives traces. A destination whose `enabled` is false keeps its other settings.
- `endpoint_url` (String) The full URL that the API posts traces to, exactly as registered, or `null` if the destination doesn't have one.

When it is `null`, the API posts traces to the destination's `endpoint_url` with `/v1/traces` appended.
- `max_content_bytes` (Number) The most bytes of content that one exported span can contain, or `null` if only the API's maximum applies.

Content means model prompts and responses, and tool inputs and outputs. The API shortens longer content to this size before it delivers the span. A destination whose `content_mode` is `metadata_only` keeps this value. It applies once `content_mode` is `content`.


<a id="nestedatt--workspaces"></a>
### Nested Schema for `workspaces`

Read-Only:

- `all` (Attributes) (see [below for nested schema](#nestedatt--workspaces--all))
- `exclude` (Attributes) (see [below for nested schema](#nestedatt--workspaces--exclude))
- `include` (Attributes) (see [below for nested schema](#nestedatt--workspaces--include))

<a id="nestedatt--workspaces--all"></a>
### Nested Schema for `workspaces.all`


<a id="nestedatt--workspaces--exclude"></a>
### Nested Schema for `workspaces.exclude`


<a id="nestedatt--workspaces--include"></a>
### Nested Schema for `workspaces.include`
