---
# generated by https://github.com/hashicorp/terraform-plugin-docs
page_title: "anthropic_beta_telemetry_destinations Data Source - Anthropic"
subcategory: ""
description: |-
  
---

# anthropic_beta_telemetry_destinations (Data Source)





<!-- schema generated by tfplugindocs -->
## Schema

### Optional

- `betas` (List of String) Values to send in the `anthropic-beta` header, in addition to the provider's `betas`.
- `max_items` (Number) Maximum number of items to fetch. If unset or 0, all items are fetched.
- `workspace_ids` (List of String) Return only the destinations that cover at least one of these workspaces (`wrkspc_...`).

Send at most 100 IDs, as `workspace_ids[]`. A destination covers a workspace when its `workspaces.type` is `all`, when its `include` list has the workspace, or when its `exclude` list doesn't have it. Destinations in either state can match. An ID that isn't the ID of one of the organization's workspaces doesn't match any destination, not even one whose type is `all`.
An empty list matches nothing.

### Read-Only

- `items` (Attributes List) The items returned by the data source (see [below for nested schema](#nestedatt--items))

<a id="nestedatt--items"></a>
### Nested Schema for `items`

Read-Only:

- `created_at` (String) Time the destination was created.
- `delivery_health` (Attributes) The most recent delivery results for this destination. (see [below for nested schema](#nestedatt--items--delivery_health))
- `display_name` (String) Human-readable name for the destination. Null when none was set.
- `endpoint_url` (String) The base URL of the destination's OTLP/HTTP endpoint, exactly as registered.

The API appends the per-signal path, such as `/v1/traces`, on delivery, unless `traces.endpoint_url` is set.
- `header_names` (List of String) Names of the registered request headers. Header values are write-only and are never returned.
- `id` (String) The unique ID of the destination (`tdst_...`).
- `state` (Attributes) Whether the destination receives deliveries.

Terraform does not change `state`. To enable a destination again after the API disables it, use the Console or the API. `terraform apply -replace` also gives an enabled destination, but it deletes the old one first, so export stops if the API refuses the new one. (see [below for nested schema](#nestedatt--items--state))
- `traces` (Attributes) The destination's settings for the traces it receives. (see [below for nested schema](#nestedatt--items--traces))
- `updated_at` (String) Time of the last change to the destination's configuration or state. Changes to `delivery_health` don't change it.

An update that sets a header value always changes it, even when the value is the same as before. Adding or removing a single workspace on the destination's list doesn't change it. An update that changes the list does.
- `workspaces` (Attributes) Which of the organization's workspaces the destination covers. (see [below for nested schema](#nestedatt--items--workspaces))

<a id="nestedatt--items--delivery_health"></a>
### Nested Schema for `items.delivery_health`

Read-Only:

- `traces` (Attributes) The most recent results of the deliveries of spans to this destination. (see [below for nested schema](#nestedatt--items--delivery_health--traces))

<a id="nestedatt--items--delivery_health--traces"></a>
### Nested Schema for `items.delivery_health.traces`

Read-Only:

- `last_error` (String) A message that describes the most recent failed delivery to the destination, or `null` if no delivery has failed yet.

Examples are `temporary DNS failure`, `TLS failure`, `timeout`, `connection failure`, `invalid address`, `HTTP error (status 503)`, and `redirect (status 301)`. The message is `invalid address` both for a hostname that doesn't exist and for an address that isn't publicly routable. It never contains the endpoint's response body, a header value, a network address, or TLS details.

`last_error` and `last_error_at` always change together. A later successful delivery doesn't clear them. If `last_success_at` is later than `last_error_at`, a delivery has succeeded since this failure.

See the [OpenTelemetry export guide](https://platform.claude.com/docs/en/manage-claude/opentelemetry/api#delivery-errors) to learn the likely cause of each error.
- `last_error_at` (String) Time of the failure that `last_error` describes. Changes together with `last_error`. Null until a delivery first fails.
- `last_success_at` (String) Time of the most recent successful delivery to the destination, or `null` if no delivery has succeeded yet.



<a id="nestedatt--items--state"></a>
### Nested Schema for `items.state`

Read-Only:

- `disabled` (Attributes) (see [below for nested schema](#nestedatt--items--state--disabled))
- `enabled` (Attributes) (see [below for nested schema](#nestedatt--items--state--enabled))

<a id="nestedatt--items--state--disabled"></a>
### Nested Schema for `items.state.disabled`

Read-Only:

- `reason` (Attributes) Whether a caller or the API disabled the destination and, when the API did, why. Read-only. (see [below for nested schema](#nestedatt--items--state--disabled--reason))

<a id="nestedatt--items--state--disabled--reason"></a>
### Nested Schema for `items.state.disabled.reason`

Read-Only:

- `caller` (Attributes) (see [below for nested schema](#nestedatt--items--state--disabled--reason--caller))
- `invalid_address` (Attributes) (see [below for nested schema](#nestedatt--items--state--disabled--reason--invalid_address))
- `redirect` (Attributes) (see [below for nested schema](#nestedatt--items--state--disabled--reason--redirect))
- `sustained_failure` (Attributes) (see [below for nested schema](#nestedatt--items--state--disabled--reason--sustained_failure))

<a id="nestedatt--items--state--disabled--reason--caller"></a>
### Nested Schema for `items.state.disabled.reason.caller`


<a id="nestedatt--items--state--disabled--reason--invalid_address"></a>
### Nested Schema for `items.state.disabled.reason.invalid_address`


<a id="nestedatt--items--state--disabled--reason--redirect"></a>
### Nested Schema for `items.state.disabled.reason.redirect`


<a id="nestedatt--items--state--disabled--reason--sustained_failure"></a>
### Nested Schema for `items.state.disabled.reason.sustained_failure`




<a id="nestedatt--items--state--enabled"></a>
### Nested Schema for `items.state.enabled`



<a id="nestedatt--items--traces"></a>
### Nested Schema for `items.traces`

Read-Only:

- `content_mode` (String) What the exported spans contain.
Available values: "metadata_only", "content".
- `enabled` (Boolean) Whether the destination receives traces. A destination whose `enabled` is false keeps its other settings.
- `endpoint_url` (String) The full URL that the API posts traces to, exactly as registered, or `null` if the destination doesn't have one.

When it is `null`, the API posts traces to the destination's `endpoint_url` with `/v1/traces` appended.
- `max_content_bytes` (Number) The most bytes of content that one exported span can contain, or `null` if only the API's maximum applies.

Content means model prompts and responses, and tool inputs and outputs. The API shortens longer content to this size before it delivers the span. A destination whose `content_mode` is `metadata_only` keeps this value. It applies once `content_mode` is `content`.


<a id="nestedatt--items--workspaces"></a>
### Nested Schema for `items.workspaces`

Read-Only:

- `all` (Attributes) (see [below for nested schema](#nestedatt--items--workspaces--all))
- `exclude` (Attributes) (see [below for nested schema](#nestedatt--items--workspaces--exclude))
- `include` (Attributes) (see [below for nested schema](#nestedatt--items--workspaces--include))

<a id="nestedatt--items--workspaces--all"></a>
### Nested Schema for `items.workspaces.all`


<a id="nestedatt--items--workspaces--exclude"></a>
### Nested Schema for `items.workspaces.exclude`


<a id="nestedatt--items--workspaces--include"></a>
### Nested Schema for `items.workspaces.include`
