---
# generated by https://github.com/hashicorp/terraform-plugin-docs
page_title: "anthropic_beta_tunnel Data Source - Anthropic"
subcategory: ""
description: |-
  An MCP tunnel, which lets Anthropic reach MCP servers inside a private network. MCP server URLs whose host is a subdomain of the tunnel's domain go through it. A tunnel refuses MCP traffic until it has a certificate (anthropic_beta_tunnel_certificate).
  Use a workload identity federation token with the scope workspace:manage_tunnels or org:admin. The API refuses API keys and ant auth login logins. A tunnel belongs to the token's workspace. Tunnels work only for organizations that Anthropic has enabled.
  The tunnel's token is not an attribute, so Terraform does not store it. Get it from the Console or the API.
---

# anthropic_beta_tunnel (Data Source)

An MCP tunnel, which lets Anthropic reach MCP servers inside a private network. MCP server URLs whose host is a subdomain of the tunnel's `domain` go through it. A tunnel refuses MCP traffic until it has a certificate (`anthropic_beta_tunnel_certificate`).

Use a workload identity federation token with the scope `workspace:manage_tunnels` or `org:admin`. The API refuses API keys and `ant auth login` logins. A tunnel belongs to the token's workspace. Tunnels work only for organizations that Anthropic has enabled.

The tunnel's token is not an attribute, so Terraform does not store it. Get it from the Console or the API.



<!-- schema generated by tfplugindocs -->
## Schema

### Required

- `tunnel_id` (String) ID of the tunnel (`tnl_...`).

### Optional

- `betas` (List of String) Values to send in the `anthropic-beta` header, in addition to `mcp-tunnels-2026-06-22` (always sent) and the provider's `betas`.

### Read-Only

- `archived_at` (String) RFC 3339 datetime string indicating when the tunnel was archived. Null if it is not archived.
- `created_at` (String) RFC 3339 datetime string indicating when the tunnel was created.
- `display_name` (String) Human-readable name for the tunnel (1-255 characters). Null if unset.
- `domain` (String) Anthropic-assigned hostname for the tunnel. MCP server URLs whose host is a subdomain of this value are routed through the tunnel. Globally unique and never reused, even after the tunnel is archived.
- `id` (String) ID of the tunnel (`tnl_...`).
