---
# generated by https://github.com/hashicorp/terraform-plugin-docs
page_title: "anthropic_beta_tunnel_certificate Data Source - Anthropic"
subcategory: ""
description: |-
  A CA certificate attached to a tunnel. The server certificate of the gateway in your network must chain to it. A tunnel holds at most two certificates that are not archived, so that one can replace the other without a gap.
  The API accepts the same credentials and organizations as for anthropic_beta_tunnel.
---

# anthropic_beta_tunnel_certificate (Data Source)

A CA certificate attached to a tunnel. The server certificate of the gateway in your network must chain to it. A tunnel holds at most two certificates that are not archived, so that one can replace the other without a gap.

The API accepts the same credentials and organizations as for `anthropic_beta_tunnel`.



<!-- schema generated by tfplugindocs -->
## Schema

### Required

- `certificate_id` (String) ID of the certificate (`tcrt_...`).
- `tunnel_id` (String) ID of the tunnel (`tnl_...`).

### Optional

- `betas` (List of String) Values to send in the `anthropic-beta` header, in addition to `mcp-tunnels-2026-06-22` (always sent) and the provider's `betas`.

### Read-Only

- `archived_at` (String) RFC 3339 datetime string indicating when the certificate was archived. Null if it is still in the trusted set.
- `created_at` (String) RFC 3339 datetime string indicating when the certificate was registered.
- `expires_at` (String) RFC 3339 datetime string indicating when the certificate expires, or `null` if it does not expire.
- `fingerprint` (String) Lowercase hex SHA-256 fingerprint of the certificate's DER encoding.
- `id` (String) ID of the certificate (`tcrt_...`).
