---
# generated by https://github.com/hashicorp/terraform-plugin-docs
page_title: "anthropic_beta_tunnel_certificates Data Source - Anthropic"
subcategory: ""
description: |-
  
---

# anthropic_beta_tunnel_certificates (Data Source)





<!-- schema generated by tfplugindocs -->
## Schema

### Required

- `tunnel_id` (String) ID of the tunnel (`tnl_...`).

### Optional

- `betas` (List of String) Values to send in the `anthropic-beta` header, in addition to `mcp-tunnels-2026-06-22` (always sent) and the provider's `betas`.
- `include_archived` (Boolean) Whether to include archived certificates in the results. Defaults to false.
- `max_items` (Number) Maximum number of items to fetch. If unset or 0, all items are fetched.

### Read-Only

- `items` (Attributes List) The items returned by the data source (see [below for nested schema](#nestedatt--items))

<a id="nestedatt--items"></a>
### Nested Schema for `items`

Read-Only:

- `archived_at` (String) RFC 3339 datetime string indicating when the certificate was archived. Null if it is still in the trusted set.
- `created_at` (String) RFC 3339 datetime string indicating when the certificate was registered.
- `expires_at` (String) RFC 3339 datetime string indicating when the certificate expires, or `null` if it does not expire.
- `fingerprint` (String) Lowercase hex SHA-256 fingerprint of the certificate's DER encoding.
- `id` (String) Unique identifier for the certificate, prefixed with `tcrt_`.
- `tunnel_id` (String) ID of the tunnel the certificate is registered against.
