---
# generated by https://github.com/hashicorp/terraform-plugin-docs
page_title: "anthropic_beta_tunnels Data Source - Anthropic"
subcategory: ""
description: |-
  
---

# anthropic_beta_tunnels (Data Source)





<!-- schema generated by tfplugindocs -->
## Schema

### Optional

- `betas` (List of String) Values to send in the `anthropic-beta` header, in addition to `mcp-tunnels-2026-06-22` (always sent) and the provider's `betas`.
- `include_archived` (Boolean) Whether to include archived tunnels in the results. Defaults to false.
- `max_items` (Number) Maximum number of items to fetch. If unset or 0, all items are fetched.

### Read-Only

- `items` (Attributes List) The items returned by the data source (see [below for nested schema](#nestedatt--items))

<a id="nestedatt--items"></a>
### Nested Schema for `items`

Read-Only:

- `archived_at` (String) RFC 3339 datetime string indicating when the tunnel was archived. Null if it is not archived.
- `created_at` (String) RFC 3339 datetime string indicating when the tunnel was created.
- `display_name` (String) Human-readable name for the tunnel (1-255 characters). Null if unset.
- `domain` (String) Anthropic-assigned hostname for the tunnel. MCP server URLs whose host is a subdomain of this value are routed through the tunnel. Globally unique and never reused, even after the tunnel is archived.
- `id` (String) Unique identifier for the tunnel, prefixed with `tnl_`.
