---
# generated by https://github.com/hashicorp/terraform-plugin-docs
page_title: "anthropic_beta_vault Data Source - Anthropic"
subcategory: ""
description: |-
  A vault that stores credentials for use by agents during sessions.
---

# anthropic_beta_vault (Data Source)

A vault that stores credentials for use by agents during sessions.



<!-- schema generated by tfplugindocs -->
## Schema

### Required

- `vault_id` (String) Unique identifier of the vault to retrieve.

### Optional

- `betas` (List of String) Values to send in the `anthropic-beta` header, in addition to `managed-agents-2026-04-01` (always sent) and the provider's `betas`.

### Read-Only

- `archived_at` (String) When the vault was archived. Null if not archived.
- `created_at` (String) A timestamp in RFC 3339 format
- `display_name` (String) Human-readable name for the vault.
- `id` (String) Unique identifier of the vault to retrieve.
- `metadata` (Map of String) Arbitrary key-value metadata attached to the vault.
- `updated_at` (String) A timestamp in RFC 3339 format
