---
# generated by https://github.com/hashicorp/terraform-plugin-docs
page_title: "anthropic_beta_vault_credential Data Source - Anthropic"
subcategory: ""
description: |-
  A credential stored in a vault. Sensitive fields are never returned in responses.
---

# anthropic_beta_vault_credential (Data Source)

A credential stored in a vault. Sensitive fields are never returned in responses.



<!-- schema generated by tfplugindocs -->
## Schema

### Required

- `credential_id` (String) Unique identifier of the credential to retrieve.
- `vault_id` (String) Identifier of the vault containing the credential.

### Optional

- `betas` (List of String) Values to send in the `anthropic-beta` header, in addition to `managed-agents-2026-04-01` (always sent) and the provider's `betas`.

### Read-Only

- `archived_at` (String) When the credential was archived. Null if not archived.
- `auth` (Attributes) Authentication configuration for this credential. (see [below for nested schema](#nestedatt--auth))
- `created_at` (String) A timestamp in RFC 3339 format
- `display_name` (String) Human-readable name for the credential.
- `id` (String) Unique identifier of the credential to retrieve.
- `metadata` (Map of String) Arbitrary key-value metadata attached to the credential.
- `updated_at` (String) A timestamp in RFC 3339 format

<a id="nestedatt--auth"></a>
### Nested Schema for `auth`

Read-Only:

- `environment_variable` (Attributes) (see [below for nested schema](#nestedatt--auth--environment_variable))
- `mcp_oauth` (Attributes) (see [below for nested schema](#nestedatt--auth--mcp_oauth))
- `static_bearer` (Attributes) (see [below for nested schema](#nestedatt--auth--static_bearer))

<a id="nestedatt--auth--environment_variable"></a>
### Nested Schema for `auth.environment_variable`

Read-Only:

- `injection_location` (Attributes) Where in the outbound request the secret value is substituted. (see [below for nested schema](#nestedatt--auth--environment_variable--injection_location))
- `networking` (Attributes) Outbound hosts the secret value is substituted on. (see [below for nested schema](#nestedatt--auth--environment_variable--networking))
- `secret_name` (String) Name of the environment variable.

<a id="nestedatt--auth--environment_variable--injection_location"></a>
### Nested Schema for `auth.environment_variable.injection_location`

Read-Only:

- `body` (Boolean) Whether the placeholder is substituted in the request body.
- `header` (Boolean) Whether the placeholder is substituted in request header values.


<a id="nestedatt--auth--environment_variable--networking"></a>
### Nested Schema for `auth.environment_variable.networking`

Read-Only:

- `limited` (Attributes) (see [below for nested schema](#nestedatt--auth--environment_variable--networking--limited))
- `unrestricted` (Attributes) (see [below for nested schema](#nestedatt--auth--environment_variable--networking--unrestricted))

<a id="nestedatt--auth--environment_variable--networking--limited"></a>
### Nested Schema for `auth.environment_variable.networking.limited`

Read-Only:

- `allowed_hosts` (List of String) The destination hosts of the outbound requests that the credential's secret is substituted into.

An entry matches the request host exactly. An entry such as `*.example.com` matches any subdomain of `example.com` but not `example.com` itself.


<a id="nestedatt--auth--environment_variable--networking--unrestricted"></a>
### Nested Schema for `auth.environment_variable.networking.unrestricted`




<a id="nestedatt--auth--mcp_oauth"></a>
### Nested Schema for `auth.mcp_oauth`

Read-Only:

- `expires_at` (String) When the credential's access token expires, in RFC 3339. Absent if the expiry isn't known.
- `mcp_server_url` (String, Sensitive) URL of the MCP server this credential authenticates against.
- `refresh` (Attributes) Refresh token configuration, if the credential supports token refresh. (see [below for nested schema](#nestedatt--auth--mcp_oauth--refresh))

<a id="nestedatt--auth--mcp_oauth--refresh"></a>
### Nested Schema for `auth.mcp_oauth.refresh`

Read-Only:

- `client_id` (String) The OAuth client ID used when refreshing the access token.
- `resource` (String) OAuth resource indicator.
- `scope` (String) OAuth scope for the refresh request.
- `token_endpoint` (String, Sensitive) Token endpoint URL used to refresh the access token.
- `token_endpoint_auth` (Attributes) (see [below for nested schema](#nestedatt--auth--mcp_oauth--refresh--token_endpoint_auth))

<a id="nestedatt--auth--mcp_oauth--refresh--token_endpoint_auth"></a>
### Nested Schema for `auth.mcp_oauth.refresh.token_endpoint_auth`

Read-Only:

- `client_secret_basic` (Attributes) (see [below for nested schema](#nestedatt--auth--mcp_oauth--refresh--token_endpoint_auth--client_secret_basic))
- `client_secret_post` (Attributes) (see [below for nested schema](#nestedatt--auth--mcp_oauth--refresh--token_endpoint_auth--client_secret_post))
- `none` (Attributes) (see [below for nested schema](#nestedatt--auth--mcp_oauth--refresh--token_endpoint_auth--none))

<a id="nestedatt--auth--mcp_oauth--refresh--token_endpoint_auth--client_secret_basic"></a>
### Nested Schema for `auth.mcp_oauth.refresh.token_endpoint_auth.client_secret_basic`


<a id="nestedatt--auth--mcp_oauth--refresh--token_endpoint_auth--client_secret_post"></a>
### Nested Schema for `auth.mcp_oauth.refresh.token_endpoint_auth.client_secret_post`


<a id="nestedatt--auth--mcp_oauth--refresh--token_endpoint_auth--none"></a>
### Nested Schema for `auth.mcp_oauth.refresh.token_endpoint_auth.none`





<a id="nestedatt--auth--static_bearer"></a>
### Nested Schema for `auth.static_bearer`

Read-Only:

- `mcp_server_url` (String, Sensitive) URL of the MCP server this credential authenticates against.
