---
# generated by https://github.com/hashicorp/terraform-plugin-docs
page_title: "anthropic_beta_vault_credentials Data Source - Anthropic"
subcategory: ""
description: |-
  
---

# anthropic_beta_vault_credentials (Data Source)





<!-- schema generated by tfplugindocs -->
## Schema

### Required

- `vault_id` (String) Identifier of the vault to list credentials for.

### Optional

- `betas` (List of String) Values to send in the `anthropic-beta` header, in addition to `managed-agents-2026-04-01` (always sent) and the provider's `betas`.
- `include_archived` (Boolean) Whether to include archived credentials in the results. Defaults to `false`.
- `max_items` (Number) Maximum number of items to fetch. If unset or 0, all items are fetched.

### Read-Only

- `items` (Attributes List) The items returned by the data source (see [below for nested schema](#nestedatt--items))

<a id="nestedatt--items"></a>
### Nested Schema for `items`

Read-Only:

- `archived_at` (String) When the credential was archived. Null if not archived.
- `auth` (Attributes) Authentication configuration for this credential. (see [below for nested schema](#nestedatt--items--auth))
- `created_at` (String) A timestamp in RFC 3339 format
- `display_name` (String) Human-readable name for the credential.
- `id` (String) The unique ID of the credential (`vcrd_...`).
- `metadata` (Map of String) Arbitrary key-value metadata attached to the credential.
- `updated_at` (String) A timestamp in RFC 3339 format
- `vault_id` (String) Identifier of the vault this credential belongs to.

<a id="nestedatt--items--auth"></a>
### Nested Schema for `items.auth`

Read-Only:

- `environment_variable` (Attributes) (see [below for nested schema](#nestedatt--items--auth--environment_variable))
- `mcp_oauth` (Attributes) (see [below for nested schema](#nestedatt--items--auth--mcp_oauth))
- `static_bearer` (Attributes) (see [below for nested schema](#nestedatt--items--auth--static_bearer))

<a id="nestedatt--items--auth--environment_variable"></a>
### Nested Schema for `items.auth.environment_variable`

Read-Only:

- `injection_location` (Attributes) Where in the outbound request the secret value is substituted. (see [below for nested schema](#nestedatt--items--auth--environment_variable--injection_location))
- `networking` (Attributes) Outbound hosts the secret value is substituted on. (see [below for nested schema](#nestedatt--items--auth--environment_variable--networking))
- `secret_name` (String) Name of the environment variable.

<a id="nestedatt--items--auth--environment_variable--injection_location"></a>
### Nested Schema for `items.auth.environment_variable.injection_location`

Read-Only:

- `body` (Boolean) Whether the placeholder is substituted in the request body.
- `header` (Boolean) Whether the placeholder is substituted in request header values.


<a id="nestedatt--items--auth--environment_variable--networking"></a>
### Nested Schema for `items.auth.environment_variable.networking`

Read-Only:

- `limited` (Attributes) (see [below for nested schema](#nestedatt--items--auth--environment_variable--networking--limited))
- `unrestricted` (Attributes) (see [below for nested schema](#nestedatt--items--auth--environment_variable--networking--unrestricted))

<a id="nestedatt--items--auth--environment_variable--networking--limited"></a>
### Nested Schema for `items.auth.environment_variable.networking.limited`

Read-Only:

- `allowed_hosts` (List of String) The destination hosts of the outbound requests that the credential's secret is substituted into.

An entry matches the request host exactly. An entry such as `*.example.com` matches any subdomain of `example.com` but not `example.com` itself.


<a id="nestedatt--items--auth--environment_variable--networking--unrestricted"></a>
### Nested Schema for `items.auth.environment_variable.networking.unrestricted`




<a id="nestedatt--items--auth--mcp_oauth"></a>
### Nested Schema for `items.auth.mcp_oauth`

Read-Only:

- `expires_at` (String) When the credential's access token expires, in RFC 3339. Absent if the expiry isn't known.
- `mcp_server_url` (String, Sensitive) URL of the MCP server this credential authenticates against.
- `refresh` (Attributes) Refresh token configuration, if the credential supports token refresh. (see [below for nested schema](#nestedatt--items--auth--mcp_oauth--refresh))

<a id="nestedatt--items--auth--mcp_oauth--refresh"></a>
### Nested Schema for `items.auth.mcp_oauth.refresh`

Read-Only:

- `client_id` (String) The OAuth client ID used when refreshing the access token.
- `resource` (String) OAuth resource indicator.
- `scope` (String) OAuth scope for the refresh request.
- `token_endpoint` (String, Sensitive) Token endpoint URL used to refresh the access token.
- `token_endpoint_auth` (Attributes) (see [below for nested schema](#nestedatt--items--auth--mcp_oauth--refresh--token_endpoint_auth))

<a id="nestedatt--items--auth--mcp_oauth--refresh--token_endpoint_auth"></a>
### Nested Schema for `items.auth.mcp_oauth.refresh.token_endpoint_auth`

Read-Only:

- `client_secret_basic` (Attributes) (see [below for nested schema](#nestedatt--items--auth--mcp_oauth--refresh--token_endpoint_auth--client_secret_basic))
- `client_secret_post` (Attributes) (see [below for nested schema](#nestedatt--items--auth--mcp_oauth--refresh--token_endpoint_auth--client_secret_post))
- `none` (Attributes) (see [below for nested schema](#nestedatt--items--auth--mcp_oauth--refresh--token_endpoint_auth--none))

<a id="nestedatt--items--auth--mcp_oauth--refresh--token_endpoint_auth--client_secret_basic"></a>
### Nested Schema for `items.auth.mcp_oauth.refresh.token_endpoint_auth.client_secret_basic`


<a id="nestedatt--items--auth--mcp_oauth--refresh--token_endpoint_auth--client_secret_post"></a>
### Nested Schema for `items.auth.mcp_oauth.refresh.token_endpoint_auth.client_secret_post`


<a id="nestedatt--items--auth--mcp_oauth--refresh--token_endpoint_auth--none"></a>
### Nested Schema for `items.auth.mcp_oauth.refresh.token_endpoint_auth.none`





<a id="nestedatt--items--auth--static_bearer"></a>
### Nested Schema for `items.auth.static_bearer`

Read-Only:

- `mcp_server_url` (String, Sensitive) URL of the MCP server this credential authenticates against.
