---
# generated by https://github.com/hashicorp/terraform-plugin-docs
page_title: "anthropic_beta_vaults Data Source - Anthropic"
subcategory: ""
description: |-
  
---

# anthropic_beta_vaults (Data Source)





<!-- schema generated by tfplugindocs -->
## Schema

### Optional

- `betas` (List of String) Values to send in the `anthropic-beta` header, in addition to `managed-agents-2026-04-01` (always sent) and the provider's `betas`.
- `include_archived` (Boolean) Whether to include archived vaults in the results. Defaults to `false`.
- `max_items` (Number) Maximum number of items to fetch. If unset or 0, all items are fetched.

### Read-Only

- `items` (Attributes List) The items returned by the data source (see [below for nested schema](#nestedatt--items))

<a id="nestedatt--items"></a>
### Nested Schema for `items`

Read-Only:

- `archived_at` (String) When the vault was archived. Null if not archived.
- `created_at` (String) A timestamp in RFC 3339 format
- `display_name` (String) Human-readable name for the vault.
- `id` (String) The unique ID of the vault (`vlt_...`).
- `metadata` (Map of String) Arbitrary key-value metadata attached to the vault.
- `updated_at` (String) A timestamp in RFC 3339 format
