---
# generated by https://github.com/hashicorp/terraform-plugin-docs
page_title: "anthropic_beta_workspace Data Source - Anthropic"
subcategory: ""
description: |-
  A workspace, with the arguments that are still in beta. It's the same workspace that anthropic_workspace manages. This type adds inference_data_privacy, which attaches External Storage. Manage a workspace with one of the two types, not both.
  To move a workspace here from anthropic_workspace, add a removed block with lifecycle { destroy = false } for the old address and an import block for the new one. Before Terraform 1.7, run terraform state rm on the old address and terraform import on the new one. Changing only the type in the resource block doesn't move it. That plan fails while deletion_protection is on, and otherwise archives the workspace and creates another.
---

# anthropic_beta_workspace (Data Source)

A workspace, with the arguments that are still in beta. It's the same workspace that `anthropic_workspace` manages. This type adds `inference_data_privacy`, which attaches External Storage. Manage a workspace with one of the two types, not both.

To move a workspace here from `anthropic_workspace`, add a `removed` block with `lifecycle { destroy = false }` for the old address and an `import` block for the new one. Before Terraform 1.7, run `terraform state rm` on the old address and `terraform import` on the new one. Changing only the type in the `resource` block doesn't move it. That plan fails while `deletion_protection` is on, and otherwise archives the workspace and creates another.



<!-- schema generated by tfplugindocs -->
## Schema

### Required

- `workspace_id` (String) ID of the Workspace.

### Optional

- `betas` (List of String) Values to send in the `anthropic-beta` header, in addition to the provider's `betas`.

### Read-Only

- `archived_at` (String) RFC 3339 datetime string indicating when the Workspace was archived, or `null` if the Workspace is not archived.
- `compartment_id` (String) Identifier for this Workspace's encryption compartment. When you configure an
AWS KMS customer-managed encryption key (CMEK) that isn't bound to a user
profile, reference this value in your KMS key-policy condition so the key is
scoped to this compartment. On GCP and Azure, Anthropic enforces the compartment
binding automatically; you do not need to reference this value in your key
configuration. See the CMEK integration guide for the required key
configuration; unless your organization is on Claude Platform on AWS, it
includes a separate value used during key validation. On Claude Platform on AWS
there is no separate validation value: your organization's own key is validated
against this Workspace's own value when it is attached, so if its key policy
uses the compartment condition, add this value to it before attaching the key.
- `created_at` (String) RFC 3339 datetime string indicating when the Workspace was created.
- `data_residency` (Attributes) Data residency configuration. (see [below for nested schema](#nestedatt--data_residency))
- `display_color` (String) Hex color code representing the Workspace in the Anthropic Console.
- `external_key_id` (String) ID of the customer-managed encryption key (CMEK) configuration to use for this
Workspace. Setting this field requires CMEK to be enabled for your
organization. When set, data stored for this Workspace is encrypted with the
referenced key. Create key configurations with the External Keys API. On
Claude Platform on AWS the value for an AWS KMS key is the key's ARN, and your
organization's own key must be a single-Region key in the same Region as the
Workspace. If that key is outside the Workspace's AWS account, it can be attached
only by updating an active Workspace. On that platform the key is validated
against this Workspace when it is attached, so a key-policy problem is reported
as an error on this request. This field is write-once: once a key is attached to
a Workspace it cannot be detached or replaced. To rotate key material, rotate
the underlying key on your cloud KMS; the `external_key_id` stays the same.
- `id` (String) ID of the Workspace.
- `inference_data_privacy` (Attributes) Where the Workspace's retained inference data and transcript copies go, and whether Anthropic's human review applies. Terraform reads this attribute only if you put `efs-2026-10-01` in `betas`. The attribute includes `safeguards_storage` even if your organization doesn't have External Storage enabled. Each of the other nested attributes has a value only if the corresponding feature is enabled. (see [below for nested schema](#nestedatt--inference_data_privacy))
- `name` (String) Name of the Workspace.
- `tags` (Map of String) User-defined tags as string key-value pairs. Keys may not begin with `anthropic`.
- `user_profile_id` (String) ID of the user profile attached to the Workspace, or null if it has none. Every inference request through a Workspace that has a user profile must name that profile.

<a id="nestedatt--data_residency"></a>
### Nested Schema for `data_residency`

Read-Only:

- `allowed_inference_geos` (List of String) Permitted inference geo values. 'unrestricted' means all geos are allowed.
Here the API value "unrestricted" is the one-element list `["unrestricted"]`.
- `default_inference_geo` (String) Default inference geo applied when requests omit the parameter.
Available values: "global", "us".
- `workspace_geo` (String) Geographic region for workspace data storage. Immutable after creation.
Available values: "us".


<a id="nestedatt--inference_data_privacy"></a>
### Nested Schema for `inference_data_privacy`

Read-Only:

- `human_review` (Attributes) The Workspace's human review setting. Human review is off only while this is `disabled` and Anthropic's approval stands. (see [below for nested schema](#nestedatt--inference_data_privacy--human_review))
- `safeguards_storage` (Attributes) Where the data Anthropic's safeguards systems retain for the Workspace goes. `external` sends it to the External Storage that `external_storage_id` names. `internal` means no External Storage: it goes to Anthropic's storage or, on a cloud provider's platform, to that provider's storage. `none` means that the organization's zero data retention applies, even if External Storage is still attached. A recent change may not have taken effect yet. (see [below for nested schema](#nestedatt--inference_data_privacy--safeguards_storage))
- `transcripts_storage` (Attributes) Where copies of the Workspace's transcripts and its cases (Anthropic's safety findings about those transcripts) go. `external` sends them to the External Storage that `external_storage_id` names. `internal` means no External Storage, so no copies are made. A recent change may not have taken effect yet. (see [below for nested schema](#nestedatt--inference_data_privacy--transcripts_storage))

<a id="nestedatt--inference_data_privacy--human_review"></a>
### Nested Schema for `inference_data_privacy.human_review`

Read-Only:

- `type` (String) Available values: "disabled", "enabled".


<a id="nestedatt--inference_data_privacy--safeguards_storage"></a>
### Nested Schema for `inference_data_privacy.safeguards_storage`

Read-Only:

- `external` (Attributes) (see [below for nested schema](#nestedatt--inference_data_privacy--safeguards_storage--external))
- `internal` (Attributes) (see [below for nested schema](#nestedatt--inference_data_privacy--safeguards_storage--internal))
- `none` (Attributes) (see [below for nested schema](#nestedatt--inference_data_privacy--safeguards_storage--none))

<a id="nestedatt--inference_data_privacy--safeguards_storage--external"></a>
### Nested Schema for `inference_data_privacy.safeguards_storage.external`

Read-Only:

- `external_storage_id` (String) The External Storage ID, which starts with `estrg_`. Through Claude Platform on AWS, storage whose `provider_config.type` is `aws` has its bucket ARN as its ID instead: `arn:<partition>:s3:::<bucket_name>`, where `<partition>` is the partition of the bucket's region.


<a id="nestedatt--inference_data_privacy--safeguards_storage--internal"></a>
### Nested Schema for `inference_data_privacy.safeguards_storage.internal`


<a id="nestedatt--inference_data_privacy--safeguards_storage--none"></a>
### Nested Schema for `inference_data_privacy.safeguards_storage.none`



<a id="nestedatt--inference_data_privacy--transcripts_storage"></a>
### Nested Schema for `inference_data_privacy.transcripts_storage`

Read-Only:

- `external` (Attributes) (see [below for nested schema](#nestedatt--inference_data_privacy--transcripts_storage--external))
- `internal` (Attributes) (see [below for nested schema](#nestedatt--inference_data_privacy--transcripts_storage--internal))
- `none` (Attributes) (see [below for nested schema](#nestedatt--inference_data_privacy--transcripts_storage--none))

<a id="nestedatt--inference_data_privacy--transcripts_storage--external"></a>
### Nested Schema for `inference_data_privacy.transcripts_storage.external`

Read-Only:

- `external_storage_id` (String) The External Storage ID, which starts with `estrg_`. Through Claude Platform on AWS, storage whose `provider_config.type` is `aws` has its bucket ARN as its ID instead: `arn:<partition>:s3:::<bucket_name>`, where `<partition>` is the partition of the bucket's region.


<a id="nestedatt--inference_data_privacy--transcripts_storage--internal"></a>
### Nested Schema for `inference_data_privacy.transcripts_storage.internal`


<a id="nestedatt--inference_data_privacy--transcripts_storage--none"></a>
### Nested Schema for `inference_data_privacy.transcripts_storage.none`
