---
# generated by https://github.com/hashicorp/terraform-plugin-docs
page_title: "anthropic_beta_workspaces Data Source - Anthropic"
subcategory: ""
description: |-
  
---

# anthropic_beta_workspaces (Data Source)





<!-- schema generated by tfplugindocs -->
## Schema

### Optional

- `betas` (List of String) Values to send in the `anthropic-beta` header, in addition to the provider's `betas`.
- `ids` (List of String) Only the Workspaces with these IDs, at most 100. `include_archived` and `include_default` still apply, and IDs of Workspaces the caller can't list are left out.
An empty list matches nothing.
- `include_archived` (Boolean) Whether to include Workspaces that have been archived in the response
- `include_default` (Boolean) Whether to include the organization's default Workspace in the response
- `max_items` (Number) Maximum number of items to fetch. If unset or 0, all items are fetched.
- `user_profile_ids` (List of String) Only the Workspaces with one of these user profiles (`uprof_...`) attached. At most 10 IDs. `before_id` isn't accepted with this filter; page forward with `after_id`.
An empty list matches nothing.

### Read-Only

- `items` (Attributes List) The items returned by the data source (see [below for nested schema](#nestedatt--items))

<a id="nestedatt--items"></a>
### Nested Schema for `items`

Read-Only:

- `archived_at` (String) RFC 3339 datetime string indicating when the Workspace was archived, or `null` if the Workspace is not archived.
- `compartment_id` (String) Identifier for this Workspace's encryption compartment. When you configure an
AWS KMS customer-managed encryption key (CMEK) that isn't bound to a user
profile, reference this value in your KMS key-policy condition so the key is
scoped to this compartment. On GCP and Azure, Anthropic enforces the compartment
binding automatically; you do not need to reference this value in your key
configuration. See the CMEK integration guide for the required key
configuration; unless your organization is on Claude Platform on AWS, it
includes a separate value used during key validation. On Claude Platform on AWS
there is no separate validation value: your organization's own key is validated
against this Workspace's own value when it is attached, so if its key policy
uses the compartment condition, add this value to it before attaching the key.
- `created_at` (String) RFC 3339 datetime string indicating when the Workspace was created.
- `data_residency` (Attributes) Data residency configuration. (see [below for nested schema](#nestedatt--items--data_residency))
- `display_color` (String) Hex color code representing the Workspace in the Anthropic Console.
- `external_key_id` (String) ID of the customer-managed encryption key (CMEK) configuration to use for this
Workspace. Setting this field requires CMEK to be enabled for your
organization. When set, data stored for this Workspace is encrypted with the
referenced key. Create key configurations with the External Keys API. On
Claude Platform on AWS the value for an AWS KMS key is the key's ARN, and your
organization's own key must be a single-Region key in the same Region as the
Workspace. If that key is outside the Workspace's AWS account, it can be attached
only by updating an active Workspace. On that platform the key is validated
against this Workspace when it is attached, so a key-policy problem is reported
as an error on this request. This field is write-once: once a key is attached to
a Workspace it cannot be detached or replaced. To rotate key material, rotate
the underlying key on your cloud KMS; the `external_key_id` stays the same.
- `id` (String) ID of the Workspace.
- `inference_data_privacy` (Attributes) Where the Workspace's retained inference data and transcript copies go, and whether Anthropic's human review applies. Terraform reads this attribute only if you put `efs-2026-10-01` in `betas`. The attribute includes `safeguards_storage` even if your organization doesn't have External Storage enabled. Each of the other nested attributes has a value only if the corresponding feature is enabled. (see [below for nested schema](#nestedatt--items--inference_data_privacy))
- `name` (String) Name of the Workspace.
- `tags` (Map of String) User-defined tags as string key-value pairs. Keys may not begin with `anthropic`.
- `user_profile_id` (String) ID of the user profile attached to the Workspace, or null if it has none. Every inference request through a Workspace that has a user profile must name that profile.

<a id="nestedatt--items--data_residency"></a>
### Nested Schema for `items.data_residency`

Read-Only:

- `allowed_inference_geos` (List of String) Permitted inference geo values. 'unrestricted' means all geos are allowed.
Here the API value "unrestricted" is the one-element list `["unrestricted"]`.
- `default_inference_geo` (String) Default inference geo applied when requests omit the parameter.
Available values: "global", "us".
- `workspace_geo` (String) Geographic region for workspace data storage. Immutable after creation.
Available values: "us".


<a id="nestedatt--items--inference_data_privacy"></a>
### Nested Schema for `items.inference_data_privacy`

Read-Only:

- `human_review` (Attributes) The Workspace's human review setting. Human review is off only while this is `disabled` and Anthropic's approval stands. (see [below for nested schema](#nestedatt--items--inference_data_privacy--human_review))
- `safeguards_storage` (Attributes) Where the data Anthropic's safeguards systems retain for the Workspace goes. `external` sends it to the External Storage that `external_storage_id` names. `internal` means no External Storage: it goes to Anthropic's storage or, on a cloud provider's platform, to that provider's storage. `none` means that the organization's zero data retention applies, even if External Storage is still attached. A recent change may not have taken effect yet. (see [below for nested schema](#nestedatt--items--inference_data_privacy--safeguards_storage))
- `transcripts_storage` (Attributes) Where copies of the Workspace's transcripts and its cases (Anthropic's safety findings about those transcripts) go. `external` sends them to the External Storage that `external_storage_id` names. `internal` means no External Storage, so no copies are made. A recent change may not have taken effect yet. (see [below for nested schema](#nestedatt--items--inference_data_privacy--transcripts_storage))

<a id="nestedatt--items--inference_data_privacy--human_review"></a>
### Nested Schema for `items.inference_data_privacy.human_review`

Read-Only:

- `type` (String) Available values: "disabled", "enabled".


<a id="nestedatt--items--inference_data_privacy--safeguards_storage"></a>
### Nested Schema for `items.inference_data_privacy.safeguards_storage`

Read-Only:

- `external` (Attributes) (see [below for nested schema](#nestedatt--items--inference_data_privacy--safeguards_storage--external))
- `internal` (Attributes) (see [below for nested schema](#nestedatt--items--inference_data_privacy--safeguards_storage--internal))
- `none` (Attributes) (see [below for nested schema](#nestedatt--items--inference_data_privacy--safeguards_storage--none))

<a id="nestedatt--items--inference_data_privacy--safeguards_storage--external"></a>
### Nested Schema for `items.inference_data_privacy.safeguards_storage.external`

Read-Only:

- `external_storage_id` (String) The External Storage ID, which starts with `estrg_`. Through Claude Platform on AWS, storage whose `provider_config.type` is `aws` has its bucket ARN as its ID instead: `arn:<partition>:s3:::<bucket_name>`, where `<partition>` is the partition of the bucket's region.


<a id="nestedatt--items--inference_data_privacy--safeguards_storage--internal"></a>
### Nested Schema for `items.inference_data_privacy.safeguards_storage.internal`


<a id="nestedatt--items--inference_data_privacy--safeguards_storage--none"></a>
### Nested Schema for `items.inference_data_privacy.safeguards_storage.none`



<a id="nestedatt--items--inference_data_privacy--transcripts_storage"></a>
### Nested Schema for `items.inference_data_privacy.transcripts_storage`

Read-Only:

- `external` (Attributes) (see [below for nested schema](#nestedatt--items--inference_data_privacy--transcripts_storage--external))
- `internal` (Attributes) (see [below for nested schema](#nestedatt--items--inference_data_privacy--transcripts_storage--internal))
- `none` (Attributes) (see [below for nested schema](#nestedatt--items--inference_data_privacy--transcripts_storage--none))

<a id="nestedatt--items--inference_data_privacy--transcripts_storage--external"></a>
### Nested Schema for `items.inference_data_privacy.transcripts_storage.external`

Read-Only:

- `external_storage_id` (String) The External Storage ID, which starts with `estrg_`. Through Claude Platform on AWS, storage whose `provider_config.type` is `aws` has its bucket ARN as its ID instead: `arn:<partition>:s3:::<bucket_name>`, where `<partition>` is the partition of the bucket's region.


<a id="nestedatt--items--inference_data_privacy--transcripts_storage--internal"></a>
### Nested Schema for `items.inference_data_privacy.transcripts_storage.internal`


<a id="nestedatt--items--inference_data_privacy--transcripts_storage--none"></a>
### Nested Schema for `items.inference_data_privacy.transcripts_storage.none`
