---
# generated by https://github.com/hashicorp/terraform-plugin-docs
page_title: "anthropic_compliance_settings Data Source - Anthropic"
subcategory: ""
description: |-
  Whether the Compliance API is turned on for the organization.
---

# anthropic_compliance_settings (Data Source)

Whether the Compliance API is turned on for the organization.



<!-- schema generated by tfplugindocs -->
## Schema

### Read-Only

- `state` (Attributes) Whether the Compliance API is enabled for this organization. (see [below for nested schema](#nestedatt--state))

<a id="nestedatt--state"></a>
### Nested Schema for `state`

Read-Only:

- `disabled` (Attributes) (see [below for nested schema](#nestedatt--state--disabled))
- `enabled` (Attributes) (see [below for nested schema](#nestedatt--state--enabled))

<a id="nestedatt--state--disabled"></a>
### Nested Schema for `state.disabled`


<a id="nestedatt--state--enabled"></a>
### Nested Schema for `state.enabled`
