---
# generated by https://github.com/hashicorp/terraform-plugin-docs
page_title: "anthropic_effective_spend_limits Data Source - Anthropic"
subcategory: ""
description: |-
  
---

# anthropic_effective_spend_limits (Data Source)





<!-- schema generated by tfplugindocs -->
## Schema

### Optional

- `max_items` (Number) Maximum number of items to fetch. If unset or 0, all items are fetched.
- `period` (List of String) Restrict the report to these limit periods. Omit to return one row per period each member resolves a spend limit for.
An empty list matches nothing.
- `user_ids` (List of String) Restrict the report to these members, by tagged user ID (`user_...`). At most 100 entries.
An empty list matches nothing.

### Read-Only

- `items` (Attributes List) The items returned by the data source (see [below for nested schema](#nestedatt--items))

<a id="nestedatt--items"></a>
### Nested Schema for `items`

Read-Only:

- `actor` (Attributes) (see [below for nested schema](#nestedatt--items--actor))
- `amount` (String) Effective limit amount as a non-negative integer decimal string in the minor unit of `currency` (cents for USD). `null` means no limit applies for this row's `period` — each period resolves independently, so another period may still cap this member.
- `auto_raise` (Attributes) The `auto_raise` of the limit that `spend_limit_id` identifies: `null` unless `source` is the member's own per-user limit (type `user`) and that limit has an automatic raise. (see [below for nested schema](#nestedatt--items--auto_raise))
- `currency` (String) ISO 4217 code of the organization's billing currency; the unit for `amount` and `period_to_date_spend`.
- `period` (String) Period this row's effective limit and spend are reported for.
Available values: "daily", "monthly", "weekly".
- `period_to_date_spend` (String) The member's spend so far in the current period, as a non-negative decimal string in the minor unit of `currency` (cents for USD). May carry fractional minor units up to three decimal places (e.g. `"12050.5"`) — metered usage is not rounded to whole cents. Reads as `"0"` when the spend reading is temporarily unavailable.
- `scope` (Attributes) (see [below for nested schema](#nestedatt--items--scope))
- `source` (Attributes) (see [below for nested schema](#nestedatt--items--source))
- `spend_limit_id` (String)

<a id="nestedatt--items--actor"></a>
### Nested Schema for `items.actor`

Read-Only:

- `scoped_api_key_actor` (Attributes) (see [below for nested schema](#nestedatt--items--actor--scoped_api_key_actor))
- `user_actor` (Attributes) Actor type. Always `user_actor`. (see [below for nested schema](#nestedatt--items--actor--user_actor))

<a id="nestedatt--items--actor--scoped_api_key_actor"></a>
### Nested Schema for `items.actor.scoped_api_key_actor`

Read-Only:

- `scoped_api_key_id` (String)


<a id="nestedatt--items--actor--user_actor"></a>
### Nested Schema for `items.actor.user_actor`

Read-Only:

- `deleted` (Boolean) True only when the underlying account has been deleted.
- `email_address` (String) The user's email address. Null when the account is unavailable or has been deleted.
- `name` (String) The user's current display name. Null when the account is unavailable, has been deleted, or has no name set.
- `user_id` (String) Tagged ID of the user.



<a id="nestedatt--items--auto_raise"></a>
### Nested Schema for `items.auto_raise`

Read-Only:

- `expires_at` (String) RFC 3339 datetime at which the raise expires: the start of the limit's next period. The limit keeps the raised amount until Anthropic reverts it some time later, so this can be in the past.
- `reverts_to` (Attributes) What the revert does: restore the member's earlier per-user amount, or remove this limit so an inherited one applies again. (see [below for nested schema](#nestedatt--items--auto_raise--reverts_to))
- `spend_limit_increase_request_id` (String) Tagged ID (`slir_...`) of the spend-limit increase request whose automatic approval set this limit.

<a id="nestedatt--items--auto_raise--reverts_to"></a>
### Nested Schema for `items.auto_raise.reverts_to`

Read-Only:

- `amount` (Attributes) Always `amount` for this variant. (see [below for nested schema](#nestedatt--items--auto_raise--reverts_to--amount))
- `inherited` (Attributes) Always `inherited` for this variant. (see [below for nested schema](#nestedatt--items--auto_raise--reverts_to--inherited))

<a id="nestedatt--items--auto_raise--reverts_to--amount"></a>
### Nested Schema for `items.auto_raise.reverts_to.amount`

Read-Only:

- `amount` (String) The per-user limit the member had before the raise, as a non-negative integer decimal string in the minor unit of the limit's `currency`.


<a id="nestedatt--items--auto_raise--reverts_to--inherited"></a>
### Nested Schema for `items.auto_raise.reverts_to.inherited`




<a id="nestedatt--items--scope"></a>
### Nested Schema for `items.scope`

Read-Only:

- `organization` (Attributes) (see [below for nested schema](#nestedatt--items--scope--organization))
- `organization_service` (Attributes) (see [below for nested schema](#nestedatt--items--scope--organization_service))
- `rbac_group` (Attributes) (see [below for nested schema](#nestedatt--items--scope--rbac_group))
- `seat_tier` (Attributes) (see [below for nested schema](#nestedatt--items--scope--seat_tier))
- `usage_tier` (Attributes) Scope type. Always `usage_tier` for this scope. (see [below for nested schema](#nestedatt--items--scope--usage_tier))
- `user` (Attributes) Scope type. Always `user` for this scope. (see [below for nested schema](#nestedatt--items--scope--user))
- `workspace` (Attributes) Scope type. Always `workspace` for this scope. (see [below for nested schema](#nestedatt--items--scope--workspace))

<a id="nestedatt--items--scope--organization"></a>
### Nested Schema for `items.scope.organization`


<a id="nestedatt--items--scope--organization_service"></a>
### Nested Schema for `items.scope.organization_service`

Read-Only:

- `service` (String)


<a id="nestedatt--items--scope--rbac_group"></a>
### Nested Schema for `items.scope.rbac_group`

Read-Only:

- `rbac_group_id` (String)


<a id="nestedatt--items--scope--seat_tier"></a>
### Nested Schema for `items.scope.seat_tier`

Read-Only:

- `seat_tier` (String)


<a id="nestedatt--items--scope--usage_tier"></a>
### Nested Schema for `items.scope.usage_tier`


<a id="nestedatt--items--scope--user"></a>
### Nested Schema for `items.scope.user`

Read-Only:

- `user_id` (String) Tagged ID of the member the spend limit applies to.


<a id="nestedatt--items--scope--workspace"></a>
### Nested Schema for `items.scope.workspace`

Read-Only:

- `workspace_id` (String) Tagged ID of the workspace the spend limit applies to.



<a id="nestedatt--items--source"></a>
### Nested Schema for `items.source`

Read-Only:

- `organization` (Attributes) (see [below for nested schema](#nestedatt--items--source--organization))
- `organization_service` (Attributes) (see [below for nested schema](#nestedatt--items--source--organization_service))
- `rbac_group` (Attributes) (see [below for nested schema](#nestedatt--items--source--rbac_group))
- `seat_tier` (Attributes) (see [below for nested schema](#nestedatt--items--source--seat_tier))
- `usage_tier` (Attributes) Scope type. Always `usage_tier` for this scope. (see [below for nested schema](#nestedatt--items--source--usage_tier))
- `user` (Attributes) Scope type. Always `user` for this scope. (see [below for nested schema](#nestedatt--items--source--user))
- `workspace` (Attributes) Scope type. Always `workspace` for this scope. (see [below for nested schema](#nestedatt--items--source--workspace))

<a id="nestedatt--items--source--organization"></a>
### Nested Schema for `items.source.organization`


<a id="nestedatt--items--source--organization_service"></a>
### Nested Schema for `items.source.organization_service`

Read-Only:

- `service` (String)


<a id="nestedatt--items--source--rbac_group"></a>
### Nested Schema for `items.source.rbac_group`

Read-Only:

- `rbac_group_id` (String)


<a id="nestedatt--items--source--seat_tier"></a>
### Nested Schema for `items.source.seat_tier`

Read-Only:

- `seat_tier` (String)


<a id="nestedatt--items--source--usage_tier"></a>
### Nested Schema for `items.source.usage_tier`


<a id="nestedatt--items--source--user"></a>
### Nested Schema for `items.source.user`

Read-Only:

- `user_id` (String) Tagged ID of the member the spend limit applies to.


<a id="nestedatt--items--source--workspace"></a>
### Nested Schema for `items.source.workspace`

Read-Only:

- `workspace_id` (String) Tagged ID of the workspace the spend limit applies to.
