---
# generated by https://github.com/hashicorp/terraform-plugin-docs
page_title: "anthropic_federation_issuer Data Source - Anthropic"
subcategory: ""
description: |-
  Registered external OIDC identity provider.
  Records an external IdP the organization trusts for the RFC 7523
  jwt-bearer grant. The issuer_url must match the JWT iss claim exactly.
---

# anthropic_federation_issuer (Data Source)

Registered external OIDC identity provider.

Records an external IdP the organization trusts for the RFC 7523
jwt-bearer grant. The `issuer_url` must match the JWT `iss` claim exactly.



<!-- schema generated by tfplugindocs -->
## Schema

### Required

- `federation_issuer_id` (String) ID of the federation issuer.

### Read-Only

- `archived_at` (String) If set, all rules referencing this issuer reject token exchange.
- `archived_by_actor_id` (String) Tagged ID (`user_`/`svac_`) of the actor that archived this issuer.
- `check_jti` (Boolean) Whether the jwt-bearer exchange enforces JTI single-use (replay protection) for tokens from this issuer. Applies only to assertions carrying a `jti` claim; tokens without one are accepted without single-use enforcement.
- `created_at` (String) When this issuer was created.
- `created_by_actor_id` (String) Tagged ID (`user_`/`svac_`) of the actor that created this issuer.
- `id` (String) ID of the federation issuer.
- `issuer_url` (String) The `iss` claim value. Incoming JWTs must match exactly.
- `jwks` (Attributes) How signing keys are obtained for signature verification. (see [below for nested schema](#nestedatt--jwks))
- `jwks_polling_disabled_at` (String) If set, Anthropic's JWKS poller has paused polling for this issuer after repeated fetch failures. Re-enable by sending `jwks_polling_disabled: false` via the issuer update endpoint (POST) once the upstream JWKS endpoint is fixed. An OAuth caller cannot send this when the issuer backs a rule with any scope other than `workspace:developer` or `workspace:inference`; use a Console session.
- `max_jwt_lifetime_seconds` (Number) Maximum allowed iat→exp spread for assertions from this issuer (1-176400 seconds, i.e. up to 49h). Assertions must carry both `iat` and `exp`; a missing `iat` is rejected.
- `name` (String) Admin-chosen slug identifier.
- `poll_status` (Attributes) Live state of Anthropic's JWKS polling for this issuer. Populated on both single-issuer retrieval and list responses, including archived issuers. Typically null for inline-key issuers (no polling), or when poll status is temporarily unavailable or polling has not started yet. (see [below for nested schema](#nestedatt--poll_status))
- `updated_at` (String) When this issuer was last updated.
- `updated_by_actor_id` (String) Tagged ID (`user_`/`svac_`) of the actor that last updated this issuer.

<a id="nestedatt--jwks"></a>
### Nested Schema for `jwks`

Read-Only:

- `discovery` (Attributes) (see [below for nested schema](#nestedatt--jwks--discovery))
- `explicit_url` (Attributes) (see [below for nested schema](#nestedatt--jwks--explicit_url))
- `inline` (Attributes) (see [below for nested schema](#nestedatt--jwks--inline))

<a id="nestedatt--jwks--discovery"></a>
### Nested Schema for `jwks.discovery`

Read-Only:

- `ca_cert_pem` (String) Optional custom CA (PEM) for TLS verification of the JWKS fetch.
- `discovery_base` (String) Set when the discovery URL differs from `issuer_url`.


<a id="nestedatt--jwks--explicit_url"></a>
### Nested Schema for `jwks.explicit_url`

Read-Only:

- `ca_cert_pem` (String) Optional custom CA (PEM) for TLS verification of the JWKS fetch.
- `url` (String) JWKS endpoint.


<a id="nestedatt--jwks--inline"></a>
### Nested Schema for `jwks.inline`

Read-Only:

- `keys` (String) Inline JWK objects.



<a id="nestedatt--poll_status"></a>
### Nested Schema for `poll_status`

Read-Only:

- `consecutive_failures` (Number) Consecutive fetch failures since the last success.
- `last_fetched_at` (String) When the last successful fetch completed.
- `next_poll_at` (String) When the next fetch is scheduled. Null if paused.
