---
# generated by https://github.com/hashicorp/terraform-plugin-docs
page_title: "anthropic_federation_issuers Data Source - Anthropic"
subcategory: ""
description: |-
  
---

# anthropic_federation_issuers (Data Source)





<!-- schema generated by tfplugindocs -->
## Schema

### Optional

- `include_archived` (Boolean) Include archived resources. Defaults to false.
- `max_items` (Number) Maximum number of items to fetch. If unset or 0, all items are fetched.

### Read-Only

- `items` (Attributes List) The items returned by the data source (see [below for nested schema](#nestedatt--items))

<a id="nestedatt--items"></a>
### Nested Schema for `items`

Read-Only:

- `archived_at` (String) If set, all rules referencing this issuer reject token exchange.
- `archived_by_actor_id` (String) Tagged ID (`user_`/`svac_`) of the actor that archived this issuer.
- `check_jti` (Boolean) Whether the jwt-bearer exchange enforces JTI single-use (replay protection) for tokens from this issuer. Applies only to assertions carrying a `jti` claim; tokens without one are accepted without single-use enforcement.
- `created_at` (String) When this issuer was created.
- `created_by_actor_id` (String) Tagged ID (`user_`/`svac_`) of the actor that created this issuer.
- `id` (String) Tagged ID of the federation issuer.
- `issuer_url` (String) The `iss` claim value. Incoming JWTs must match exactly.
- `jwks` (Attributes) How signing keys are obtained for signature verification. (see [below for nested schema](#nestedatt--items--jwks))
- `jwks_polling_disabled_at` (String) If set, Anthropic's JWKS poller has paused polling for this issuer after repeated fetch failures. Re-enable by sending `jwks_polling_disabled: false` via the issuer update endpoint (POST) once the upstream JWKS endpoint is fixed. An OAuth caller cannot send this when the issuer backs a rule with any scope other than `workspace:developer` or `workspace:inference`; use a Console session.
- `max_jwt_lifetime_seconds` (Number) Maximum allowed iat→exp spread for assertions from this issuer (1-176400 seconds, i.e. up to 49h). Assertions must carry both `iat` and `exp`; a missing `iat` is rejected.
- `name` (String) Admin-chosen slug identifier.
- `poll_status` (Attributes) Live state of Anthropic's JWKS polling for this issuer. Populated on both single-issuer retrieval and list responses, including archived issuers. Typically null for inline-key issuers (no polling), or when poll status is temporarily unavailable or polling has not started yet. (see [below for nested schema](#nestedatt--items--poll_status))
- `updated_at` (String) When this issuer was last updated.
- `updated_by_actor_id` (String) Tagged ID (`user_`/`svac_`) of the actor that last updated this issuer.

<a id="nestedatt--items--jwks"></a>
### Nested Schema for `items.jwks`

Read-Only:

- `discovery` (Attributes) (see [below for nested schema](#nestedatt--items--jwks--discovery))
- `explicit_url` (Attributes) (see [below for nested schema](#nestedatt--items--jwks--explicit_url))
- `inline` (Attributes) (see [below for nested schema](#nestedatt--items--jwks--inline))

<a id="nestedatt--items--jwks--discovery"></a>
### Nested Schema for `items.jwks.discovery`

Read-Only:

- `ca_cert_pem` (String) Optional custom CA (PEM) for TLS verification of the JWKS fetch.
- `discovery_base` (String) Set when the discovery URL differs from `issuer_url`.


<a id="nestedatt--items--jwks--explicit_url"></a>
### Nested Schema for `items.jwks.explicit_url`

Read-Only:

- `ca_cert_pem` (String) Optional custom CA (PEM) for TLS verification of the JWKS fetch.
- `url` (String) JWKS endpoint.


<a id="nestedatt--items--jwks--inline"></a>
### Nested Schema for `items.jwks.inline`

Read-Only:

- `keys` (String) Inline JWK objects.



<a id="nestedatt--items--poll_status"></a>
### Nested Schema for `items.poll_status`

Read-Only:

- `consecutive_failures` (Number) Consecutive fetch failures since the last success.
- `last_fetched_at` (String) When the last successful fetch completed.
- `next_poll_at` (String) When the next fetch is scheduled. Null if paused.
