---
# generated by https://github.com/hashicorp/terraform-plugin-docs
page_title: "anthropic_federation_rule Data Source - Anthropic"
subcategory: ""
description: |-
  Authorization rule binding an external OIDC identity to Anthropic.
  Evaluates the match conditions and mints an OAuth access token for the
  resolved target, scoped to a single workspace where the rule is enabled
  (chosen by the caller at exchange time when the rule is enabled for more
  than one). For rules enabled via workspace_ids or
  applies_to_all_workspaces, the target service account must be a member
  of that workspace (it is implicitly a member of the default workspace);
  rules carrying only the legacy workspace_id binding do not enforce
  this.
---

# anthropic_federation_rule (Data Source)

Authorization rule binding an external OIDC identity to Anthropic.

Evaluates the match conditions and mints an OAuth access token for the
resolved target, scoped to a single workspace where the rule is enabled
(chosen by the caller at exchange time when the rule is enabled for more
than one). For rules enabled via `workspace_ids` or
`applies_to_all_workspaces`, the target service account must be a member
of that workspace (it is implicitly a member of the default workspace);
rules carrying only the legacy `workspace_id` binding do not enforce
this.



<!-- schema generated by tfplugindocs -->
## Schema

### Optional

- `federation_rule_id` (String) ID of the federation rule.
- `find_one_by` (Attributes) (see [below for nested schema](#nestedatt--find_one_by))

### Read-Only

- `applies_to_all_workspaces` (Boolean) When true, this rule is enabled for every workspace in the org (including ones created after the rule). `workspace_ids` is ignored at exchange time.
- `archived_at` (String) If set, this rule is archived and rejects token exchange.
- `archived_by_actor_id` (String) Tagged ID (`user_`/`svac_`) of the actor that archived this rule.
- `created_at` (String) When this rule was created.
- `created_by_actor_id` (String) Tagged ID (`user_`/`svac_`) of the actor that created this rule.
- `description` (String) Optional free-text description.
- `id` (String) ID of the federation rule.
- `issuer_id` (String) Tagged ID of the issuer whose tokens this rule accepts.
- `issuer_name` (String) Issuer's display name at read time.
- `match` (Attributes) Conditions the verified JWT must satisfy for this rule to apply. All populated matcher fields must pass. (see [below for nested schema](#nestedatt--match))
- `name` (String) Admin-chosen slug identifier.
- `oauth_scope` (String) Space-separated OAuth scopes granted on the minted token.
- `target` (Attributes) What this rule targets. Check `type` before reading the other fields. Tokens minted via a rule whose target `type` is `service_account` act as that service account. (see [below for nested schema](#nestedatt--target))
- `token_lifetime_seconds` (Number) Lifetime in seconds of access tokens minted via this rule. Minted tokens are capped at `max(60, min(this value, 2 × remaining assertion validity))` seconds.
- `updated_at` (String) When this rule was last updated.
- `updated_by_actor_id` (String) Tagged ID (`user_`/`svac_`) of the actor that last updated this rule.
- `workspace_ids` (List of String) Tagged IDs of the workspaces this rule is enabled for. May be empty for older rules that only carry the legacy `workspace_id` binding. Ignored at exchange time when `applies_to_all_workspaces` is true (the list may still be non-empty).

<a id="nestedatt--find_one_by"></a>
### Nested Schema for `find_one_by`

Optional:

- `include_archived` (Boolean) Include archived resources. Defaults to false.
- `issuer_id` (String) Filter to rules referencing this federation issuer.


<a id="nestedatt--match"></a>
### Nested Schema for `match`

Read-Only:

- `audience` (String) Exact match against the `aud` claim (any element if array). When omitted, the JWT's `aud` must still equal Anthropic's expected audience for the issuer; setting this field overrides that default.
- `claims` (Map of String) Exact-match `{claim: value}` pairs against top-level claims. Only string-valued claims can be matched; use `condition` for non-string claims.
- `condition` (String) CEL expression over claims for logic the structural fields can't express. Must evaluate to a boolean and may reference only the `claims` variable; a constant-true expression (such as `true`) is rejected with 400.
- `subject_prefix` (String) Match the verified JWT `sub` claim. Exact match unless the value ends with `*`, in which case it is a prefix match. Example: `repo:my-org/my-repo:ref:refs/heads/main`.


<a id="nestedatt--target"></a>
### Nested Schema for `target`

Read-Only:

- `service_account` (Attributes) (see [below for nested schema](#nestedatt--target--service_account))

<a id="nestedatt--target--service_account"></a>
### Nested Schema for `target.service_account`

Read-Only:

- `service_account_id` (String) Tagged ID of the service account to mint tokens for.
- `service_account_name` (String) Service account's display name at read time. Ignored on writes.
