---
# generated by https://github.com/hashicorp/terraform-plugin-docs
page_title: "anthropic_federation_rules Data Source - Anthropic"
subcategory: ""
description: |-
  
---

# anthropic_federation_rules (Data Source)





<!-- schema generated by tfplugindocs -->
## Schema

### Optional

- `include_archived` (Boolean) Include archived resources. Defaults to false.
- `issuer_id` (String) Filter to rules referencing this federation issuer.
- `max_items` (Number) Maximum number of items to fetch. If unset or 0, all items are fetched.

### Read-Only

- `items` (Attributes List) The items returned by the data source (see [below for nested schema](#nestedatt--items))

<a id="nestedatt--items"></a>
### Nested Schema for `items`

Read-Only:

- `applies_to_all_workspaces` (Boolean) When true, this rule is enabled for every workspace in the org (including ones created after the rule). `workspace_ids` is ignored at exchange time.
- `archived_at` (String) If set, this rule is archived and rejects token exchange.
- `archived_by_actor_id` (String) Tagged ID (`user_`/`svac_`) of the actor that archived this rule.
- `created_at` (String) When this rule was created.
- `created_by_actor_id` (String) Tagged ID (`user_`/`svac_`) of the actor that created this rule.
- `description` (String) Optional free-text description.
- `id` (String) Tagged ID of the federation rule.
- `issuer_id` (String) Tagged ID of the issuer whose tokens this rule accepts.
- `issuer_name` (String) Issuer's display name at read time.
- `match` (Attributes) Conditions the verified JWT must satisfy for this rule to apply. All populated matcher fields must pass. (see [below for nested schema](#nestedatt--items--match))
- `name` (String) Admin-chosen slug identifier.
- `oauth_scope` (String) Space-separated OAuth scopes granted on the minted token.
- `target` (Attributes) What this rule targets. Check `type` before reading the other fields. Tokens minted via a rule whose target `type` is `service_account` act as that service account. (see [below for nested schema](#nestedatt--items--target))
- `token_lifetime_seconds` (Number) Lifetime in seconds of access tokens minted via this rule. Minted tokens are capped at `max(60, min(this value, 2 × remaining assertion validity))` seconds.
- `updated_at` (String) When this rule was last updated.
- `updated_by_actor_id` (String) Tagged ID (`user_`/`svac_`) of the actor that last updated this rule.
- `workspace_ids` (List of String) Tagged IDs of the workspaces this rule is enabled for. May be empty for older rules that only carry the legacy `workspace_id` binding. Ignored at exchange time when `applies_to_all_workspaces` is true (the list may still be non-empty).

<a id="nestedatt--items--match"></a>
### Nested Schema for `items.match`

Read-Only:

- `audience` (String) Exact match against the `aud` claim (any element if array). When omitted, the JWT's `aud` must still equal Anthropic's expected audience for the issuer; setting this field overrides that default.
- `claims` (Map of String) Exact-match `{claim: value}` pairs against top-level claims. Only string-valued claims can be matched; use `condition` for non-string claims.
- `condition` (String) CEL expression over claims for logic the structural fields can't express. Must evaluate to a boolean and may reference only the `claims` variable; a constant-true expression (such as `true`) is rejected with 400.
- `subject_prefix` (String) Match the verified JWT `sub` claim. Exact match unless the value ends with `*`, in which case it is a prefix match. Example: `repo:my-org/my-repo:ref:refs/heads/main`.


<a id="nestedatt--items--target"></a>
### Nested Schema for `items.target`

Read-Only:

- `service_account` (Attributes) (see [below for nested schema](#nestedatt--items--target--service_account))

<a id="nestedatt--items--target--service_account"></a>
### Nested Schema for `items.target.service_account`

Read-Only:

- `service_account_id` (String) Tagged ID of the service account to mint tokens for.
- `service_account_name` (String) Service account's display name at read time. Ignored on writes.
