---
# generated by https://github.com/hashicorp/terraform-plugin-docs
page_title: "anthropic_models Data Source - Anthropic"
subcategory: ""
description: |-
  
---

# anthropic_models (Data Source)





<!-- schema generated by tfplugindocs -->
## Schema

### Optional

- `max_items` (Number) Maximum number of items to fetch. If unset or 0, all items are fetched.
- `model_lifecycle` (List of String) Filter the list to models in any of the given lifecycle stages (`active`, `deprecated`, or `retired`). Up to 3 values. When omitted, the list contains the `active` and `deprecated` models; `retired` models appear only when `retired` is requested explicitly.
An empty list matches nothing.

### Read-Only

- `items` (Attributes List) The items returned by the data source (see [below for nested schema](#nestedatt--items))

<a id="nestedatt--items"></a>
### Nested Schema for `items`

Read-Only:

- `capabilities` (Attributes) Object mapping capability names to their support details. Keys are always present for all known capabilities. (see [below for nested schema](#nestedatt--items--capabilities))
- `created_at` (String) RFC 3339 datetime string representing the time at which the model was released. May be set to an epoch value if the release date is unknown.
- `deprecated_at` (String) RFC 3339 datetime string representing the time of the model's most recent deprecation. Populated for `deprecated` and `retired` models; `null` while the model is `active`.
- `display_name` (String) A human-readable name for the model.
- `id` (String) Unique model identifier.
- `line` (String) The model line this model belongs to, such as `opus` for both Claude Opus 4.5 and Claude Opus 4.6. More lines may be added. `null` when the model belongs to no line; do not infer a line from the `id`.
Available values: "haiku", "sonnet", "opus", "fable", "mythos".
- `max_input_tokens` (Number) Maximum input context window size in tokens for this model.
- `max_tokens` (Number) Maximum value for the `max_tokens` parameter when using this model.
- `model_lifecycle` (String) The model's current lifecycle stage.

- `active`: The model is available for use, open to new adopters, and not scheduled for retirement.
- `deprecated`: The model remains callable for organizations with existing access, but is headed for retirement and closed to new adopters.
- `retired`: The model is no longer available for use; inference requests naming it fail. It remains in the catalogue as the historical record of its retirement.
Available values: "active", "deprecated", "retired".
- `retires_at` (String) RFC 3339 datetime string representing the model's currently scheduled retirement date. The schedule can be revised until retirement occurs; `null` while the model is `active` or while no retirement is scheduled. A past date on a `deprecated` model means retirement is overdue, not that it has occurred: `lifecycle` is the retirement signal.

<a id="nestedatt--items--capabilities"></a>
### Nested Schema for `items.capabilities`

Read-Only:

- `async_tools` (Attributes) Whether the model accepts async tools: the `wait_20261101` tool, a `tool_result` whose `status` is `running`, and later results for the same tool call. When `supported` is false, a request that uses any of them gets a 400 from this model. (see [below for nested schema](#nestedatt--items--capabilities--async_tools))
- `batch` (Attributes) Whether the model supports the Batch API. (see [below for nested schema](#nestedatt--items--capabilities--batch))
- `citations` (Attributes) Whether the model supports citation generation. (see [below for nested schema](#nestedatt--items--capabilities--citations))
- `code_execution` (Attributes) Whether code that the model runs in the code execution tool can call the request's other tools, as in programmatic tool calling and dynamic filtering for web search and web fetch. Support for the code execution tool itself is in `server_tools.code_execution`. (see [below for nested schema](#nestedatt--items--capabilities--code_execution))
- `context_management` (Attributes) Context management support and available strategies. (see [below for nested schema](#nestedatt--items--capabilities--context_management))
- `effort` (Attributes) Effort (reasoning_effort) support and available levels. (see [below for nested schema](#nestedatt--items--capabilities--effort))
- `image_input` (Attributes) Whether the model accepts image content blocks. (see [below for nested schema](#nestedatt--items--capabilities--image_input))
- `pdf_input` (Attributes) Whether the model accepts PDF content blocks. (see [below for nested schema](#nestedatt--items--capabilities--pdf_input))
- `server_tools` (Attributes) Whether this model supports the web search and code execution server tools. `supported` is true when the model supports at least one of the tools. A supported tool can still be rejected for your organization, for example when an admin has turned web search off. (see [below for nested schema](#nestedatt--items--capabilities--server_tools))
- `structured_outputs` (Attributes) Whether the model supports structured output / JSON mode / strict tool schemas. (see [below for nested schema](#nestedatt--items--capabilities--structured_outputs))
- `thinking` (Attributes) Thinking capability and supported type configurations. (see [below for nested schema](#nestedatt--items--capabilities--thinking))

<a id="nestedatt--items--capabilities--async_tools"></a>
### Nested Schema for `items.capabilities.async_tools`

Read-Only:

- `supported` (Boolean) Whether this capability is supported by the model.


<a id="nestedatt--items--capabilities--batch"></a>
### Nested Schema for `items.capabilities.batch`

Read-Only:

- `supported` (Boolean) Whether this capability is supported by the model.


<a id="nestedatt--items--capabilities--citations"></a>
### Nested Schema for `items.capabilities.citations`

Read-Only:

- `supported` (Boolean) Whether this capability is supported by the model.


<a id="nestedatt--items--capabilities--code_execution"></a>
### Nested Schema for `items.capabilities.code_execution`

Read-Only:

- `supported` (Boolean) Whether this capability is supported by the model.


<a id="nestedatt--items--capabilities--context_management"></a>
### Nested Schema for `items.capabilities.context_management`

Read-Only:

- `clear_thinking_20251015` (Attributes) Whether the clear_thinking_20251015 strategy is supported. (see [below for nested schema](#nestedatt--items--capabilities--context_management--clear_thinking_20251015))
- `clear_tool_uses_20250919` (Attributes) Whether the clear_tool_uses_20250919 strategy is supported. (see [below for nested schema](#nestedatt--items--capabilities--context_management--clear_tool_uses_20250919))
- `compact_20260112` (Attributes) Whether the compact_20260112 strategy is supported. (see [below for nested schema](#nestedatt--items--capabilities--context_management--compact_20260112))
- `supported` (Boolean) Whether this capability is supported by the model.

<a id="nestedatt--items--capabilities--context_management--clear_thinking_20251015"></a>
### Nested Schema for `items.capabilities.context_management.clear_thinking_20251015`

Read-Only:

- `supported` (Boolean) Whether this capability is supported by the model.


<a id="nestedatt--items--capabilities--context_management--clear_tool_uses_20250919"></a>
### Nested Schema for `items.capabilities.context_management.clear_tool_uses_20250919`

Read-Only:

- `supported` (Boolean) Whether this capability is supported by the model.


<a id="nestedatt--items--capabilities--context_management--compact_20260112"></a>
### Nested Schema for `items.capabilities.context_management.compact_20260112`

Read-Only:

- `supported` (Boolean) Whether this capability is supported by the model.



<a id="nestedatt--items--capabilities--effort"></a>
### Nested Schema for `items.capabilities.effort`

Read-Only:

- `high` (Attributes) Whether the model supports high effort level. (see [below for nested schema](#nestedatt--items--capabilities--effort--high))
- `low` (Attributes) Whether the model supports low effort level. (see [below for nested schema](#nestedatt--items--capabilities--effort--low))
- `max` (Attributes) Whether the model supports max effort level. (see [below for nested schema](#nestedatt--items--capabilities--effort--max))
- `medium` (Attributes) Whether the model supports medium effort level. (see [below for nested schema](#nestedatt--items--capabilities--effort--medium))
- `supported` (Boolean) Whether this capability is supported by the model.
- `xhigh` (Attributes) Whether the model supports xhigh effort level. (see [below for nested schema](#nestedatt--items--capabilities--effort--xhigh))

<a id="nestedatt--items--capabilities--effort--high"></a>
### Nested Schema for `items.capabilities.effort.high`

Read-Only:

- `supported` (Boolean) Whether this capability is supported by the model.


<a id="nestedatt--items--capabilities--effort--low"></a>
### Nested Schema for `items.capabilities.effort.low`

Read-Only:

- `supported` (Boolean) Whether this capability is supported by the model.


<a id="nestedatt--items--capabilities--effort--max"></a>
### Nested Schema for `items.capabilities.effort.max`

Read-Only:

- `supported` (Boolean) Whether this capability is supported by the model.


<a id="nestedatt--items--capabilities--effort--medium"></a>
### Nested Schema for `items.capabilities.effort.medium`

Read-Only:

- `supported` (Boolean) Whether this capability is supported by the model.


<a id="nestedatt--items--capabilities--effort--xhigh"></a>
### Nested Schema for `items.capabilities.effort.xhigh`

Read-Only:

- `supported` (Boolean) Whether this capability is supported by the model.



<a id="nestedatt--items--capabilities--image_input"></a>
### Nested Schema for `items.capabilities.image_input`

Read-Only:

- `supported` (Boolean) Whether this capability is supported by the model.


<a id="nestedatt--items--capabilities--pdf_input"></a>
### Nested Schema for `items.capabilities.pdf_input`

Read-Only:

- `supported` (Boolean) Whether this capability is supported by the model.


<a id="nestedatt--items--capabilities--server_tools"></a>
### Nested Schema for `items.capabilities.server_tools`

Read-Only:

- `code_execution` (Attributes) Whether the model supports the code execution tool: true when the model supports at least one version of the tool, not necessarily every version. (see [below for nested schema](#nestedatt--items--capabilities--server_tools--code_execution))
- `supported` (Boolean) Whether this capability is supported by the model.
- `web_search` (Attributes) Whether the model supports the web search tool: true when the model supports at least one version of the tool, not necessarily every version. (see [below for nested schema](#nestedatt--items--capabilities--server_tools--web_search))

<a id="nestedatt--items--capabilities--server_tools--code_execution"></a>
### Nested Schema for `items.capabilities.server_tools.code_execution`

Read-Only:

- `supported` (Boolean) Whether this capability is supported by the model.


<a id="nestedatt--items--capabilities--server_tools--web_search"></a>
### Nested Schema for `items.capabilities.server_tools.web_search`

Read-Only:

- `supported` (Boolean) Whether this capability is supported by the model.



<a id="nestedatt--items--capabilities--structured_outputs"></a>
### Nested Schema for `items.capabilities.structured_outputs`

Read-Only:

- `supported` (Boolean) Whether this capability is supported by the model.


<a id="nestedatt--items--capabilities--thinking"></a>
### Nested Schema for `items.capabilities.thinking`

Read-Only:

- `supported` (Boolean) Whether this capability is supported by the model.
- `types` (Attributes) Supported thinking type configurations. (see [below for nested schema](#nestedatt--items--capabilities--thinking--types))

<a id="nestedatt--items--capabilities--thinking--types"></a>
### Nested Schema for `items.capabilities.thinking.types`

Read-Only:

- `adaptive` (Attributes) Whether the model accepts thinking with type 'adaptive' (the model decides whether and how much to think). (see [below for nested schema](#nestedatt--items--capabilities--thinking--types--adaptive))
- `between_tools` (Attributes) Whether the model accepts thinking with type 'between_tools' (thinking turned off, and any short progress updates the model writes between tool calls come back as thinking blocks). False exactly when a request that sends it gets a 400 from this model. A request that sends 'between_tools' can still be rejected for another reason, such as an effort level the model does not allow with thinking off. (see [below for nested schema](#nestedatt--items--capabilities--thinking--types--between_tools))
- `disabled` (Attributes) Whether the model accepts thinking with type 'disabled' (thinking turned off). False exactly when a request that sends it gets a 400 from this model. True on a model that does not support thinking. A request that sends 'disabled' can still be rejected for another reason, such as an effort level the model does not allow with thinking off. (see [below for nested schema](#nestedatt--items--capabilities--thinking--types--disabled))
- `enabled` (Attributes) Whether the model accepts thinking with type 'enabled' (extended thinking with a caller-set `budget_tokens`). (see [below for nested schema](#nestedatt--items--capabilities--thinking--types--enabled))

<a id="nestedatt--items--capabilities--thinking--types--adaptive"></a>
### Nested Schema for `items.capabilities.thinking.types.adaptive`

Read-Only:

- `supported` (Boolean) Whether this capability is supported by the model.


<a id="nestedatt--items--capabilities--thinking--types--between_tools"></a>
### Nested Schema for `items.capabilities.thinking.types.between_tools`

Read-Only:

- `supported` (Boolean) Whether this capability is supported by the model.


<a id="nestedatt--items--capabilities--thinking--types--disabled"></a>
### Nested Schema for `items.capabilities.thinking.types.disabled`

Read-Only:

- `supported` (Boolean) Whether this capability is supported by the model.


<a id="nestedatt--items--capabilities--thinking--types--enabled"></a>
### Nested Schema for `items.capabilities.thinking.types.enabled`

Read-Only:

- `supported` (Boolean) Whether this capability is supported by the model.
