---
# generated by https://github.com/hashicorp/terraform-plugin-docs
page_title: "anthropic_organization Data Source - Anthropic"
subcategory: ""
description: |-
  
---

# anthropic_organization (Data Source)





<!-- schema generated by tfplugindocs -->
## Schema

### Read-Only

- `id` (String) ID of the Organization.
- `name` (String) Name of the Organization.
