---
# generated by https://github.com/hashicorp/terraform-plugin-docs
page_title: "anthropic_organization_user Data Source - Anthropic"
subcategory: ""
description: |-
  
---

# anthropic_organization_user (Data Source)





<!-- schema generated by tfplugindocs -->
## Schema

### Optional

- `find_one_by` (Attributes) (see [below for nested schema](#nestedatt--find_one_by))
- `user_id` (String) ID of the User.

### Read-Only

- `added_at` (String) RFC 3339 datetime string indicating when the User joined the Organization.
- `email` (String) Email of the User.
- `id` (String) ID of the User.
- `name` (String) Name of the User.
- `role` (String) Organization role of the User.
Available values: "admin", "billing", "claude_code_user", "developer", "managed", "membership_admin", "owner", "primary_owner", "user".

<a id="nestedatt--find_one_by"></a>
### Nested Schema for `find_one_by`

Optional:

- `email` (String) Filter by user email.
- `roles` (List of String) Filter to items whose `role` equals one of the supplied values. Repeatable; values are OR'ed together.

Accepted values depend on the organization type: Console and API organizations accept `user`, `developer`, `billing`, `admin`, and `claude_code_user`; Claude Enterprise organizations accept `user`, `owner`, `primary_owner`, `membership_admin`, and `managed`.
An empty list matches nothing.
