---
# generated by https://github.com/hashicorp/terraform-plugin-docs
page_title: "anthropic_organization_users Data Source - Anthropic"
subcategory: ""
description: |-
  
---

# anthropic_organization_users (Data Source)





<!-- schema generated by tfplugindocs -->
## Schema

### Optional

- `email` (String) Filter by user email.
- `max_items` (Number) Maximum number of items to fetch. If unset or 0, all items are fetched.
- `roles` (List of String) Filter to items whose `role` equals one of the supplied values. Repeatable; values are OR'ed together.

Accepted values depend on the organization type: Console and API organizations accept `user`, `developer`, `billing`, `admin`, and `claude_code_user`; Claude Enterprise organizations accept `user`, `owner`, `primary_owner`, `membership_admin`, and `managed`.
An empty list matches nothing.

### Read-Only

- `items` (Attributes List) The items returned by the data source (see [below for nested schema](#nestedatt--items))

<a id="nestedatt--items"></a>
### Nested Schema for `items`

Read-Only:

- `added_at` (String) RFC 3339 datetime string indicating when the User joined the Organization.
- `email` (String) Email of the User.
- `id` (String) ID of the User.
- `name` (String) Name of the User.
- `role` (String) Organization role of the User.
Available values: "admin", "billing", "claude_code_user", "developer", "managed", "membership_admin", "owner", "primary_owner", "user".
