---
# generated by https://github.com/hashicorp/terraform-plugin-docs
page_title: "anthropic_rate_limits Data Source - Anthropic"
subcategory: ""
description: |-
  
---

# anthropic_rate_limits (Data Source)





<!-- schema generated by tfplugindocs -->
## Schema

### Optional

- `group_type` (String) Filter by group type.
Available values: "batch", "files", "model_group", "skills", "token_count", "web_search".
- `max_items` (Number) Maximum number of items to fetch. If unset or 0, all items are fetched.
- `model` (String) Filter to the single entry containing this model. Accepts full model names and aliases. Returns 404 if the model is not found or has no rate limits for this organization.

### Read-Only

- `items` (Attributes List) The items returned by the data source (see [below for nested schema](#nestedatt--items))

<a id="nestedatt--items"></a>
### Nested Schema for `items`

Read-Only:

- `group` (Attributes) The rate-limit group this entry's limits apply to. (see [below for nested schema](#nestedatt--items--group))
- `id` (String) Identifier of this rate-limit entry. It is stable within the organization and differs between organizations; the group's own identifier is `group.id`. Pass it as `rate_limit_id` to set a workspace's overrides for this group.
- `limits` (Attributes List) The limiter values that apply to this group. (see [below for nested schema](#nestedatt--items--limits))
- `models` (List of String) Model names this entry's limits apply to, including aliases. `null` when `group.type` is not `"model_group"`. The list covers the models your organization has access to, so it can differ between organizations.

<a id="nestedatt--items--group"></a>
### Nested Schema for `items.group`

Read-Only:

- `batch` (Attributes) Always `batch`: the Message Batches API. (see [below for nested schema](#nestedatt--items--group--batch))
- `files` (Attributes) Always `files`: the Files API. (see [below for nested schema](#nestedatt--items--group--files))
- `model_group` (Attributes) Always `model_group`: a family of models. (see [below for nested schema](#nestedatt--items--group--model_group))
- `skills` (Attributes) Always `skills`: the Skills API. (see [below for nested schema](#nestedatt--items--group--skills))
- `token_count` (Attributes) Always `token_count`: the Token Count API. (see [below for nested schema](#nestedatt--items--group--token_count))
- `web_search` (Attributes) Always `web_search`: the Messages API web search tool. (see [below for nested schema](#nestedatt--items--group--web_search))

<a id="nestedatt--items--group--batch"></a>
### Nested Schema for `items.group.batch`

Read-Only:

- `id` (String) Opaque identifier of the rate-limit group (for example, `rlg_01VPTCmyiu5ZLsWkcxYG2pY8`). It is the same in every organization and never changes, unlike the entry's own identifier, which differs per organization.


<a id="nestedatt--items--group--files"></a>
### Nested Schema for `items.group.files`

Read-Only:

- `id` (String) Opaque identifier of the rate-limit group (for example, `rlg_01VPTCmyiu5ZLsWkcxYG2pY8`). It is the same in every organization and never changes, unlike the entry's own identifier, which differs per organization.


<a id="nestedatt--items--group--model_group"></a>
### Nested Schema for `items.group.model_group`

Read-Only:

- `display_name` (String) Human-readable name of the model group (for example, `Claude Sonnet 4.x`). For display only; it may change.
- `id` (String) Opaque identifier of the rate-limit group (for example, `rlg_01VPTCmyiu5ZLsWkcxYG2pY8`). It is the same in every organization and never changes, unlike the entry's own identifier, which differs per organization.


<a id="nestedatt--items--group--skills"></a>
### Nested Schema for `items.group.skills`

Read-Only:

- `id` (String) Opaque identifier of the rate-limit group (for example, `rlg_01VPTCmyiu5ZLsWkcxYG2pY8`). It is the same in every organization and never changes, unlike the entry's own identifier, which differs per organization.


<a id="nestedatt--items--group--token_count"></a>
### Nested Schema for `items.group.token_count`

Read-Only:

- `id` (String) Opaque identifier of the rate-limit group (for example, `rlg_01VPTCmyiu5ZLsWkcxYG2pY8`). It is the same in every organization and never changes, unlike the entry's own identifier, which differs per organization.


<a id="nestedatt--items--group--web_search"></a>
### Nested Schema for `items.group.web_search`

Read-Only:

- `id` (String) Opaque identifier of the rate-limit group (for example, `rlg_01VPTCmyiu5ZLsWkcxYG2pY8`). It is the same in every organization and never changes, unlike the entry's own identifier, which differs per organization.



<a id="nestedatt--items--limits"></a>
### Nested Schema for `items.limits`

Read-Only:

- `type` (String) The limiter type (for example, `requests_per_minute` or `input_tokens_per_minute_cache_aware`).
- `value` (Number) The configured limit value for this limiter type.
