---
# generated by https://github.com/hashicorp/terraform-plugin-docs
page_title: "anthropic_rbac_group Data Source - Anthropic"
subcategory: ""
description: |-
  
---

# anthropic_rbac_group (Data Source)





<!-- schema generated by tfplugindocs -->
## Schema

### Required

- `rbac_group_id` (String) ID of the RBAC Group.

### Read-Only

- `created_at` (String) RFC 3339 timestamp of when the RBAC Group was created.
- `id` (String) ID of the RBAC Group.
- `name` (String) Name of the RBAC Group. Not uniqueness-enforced.
- `role_ids` (List of String) RBAC Role IDs attached to this RBAC Group. Role attachment is managed in the admin settings and is read-only on this API. `null` means role data was temporarily unavailable — retry to distinguish from an empty list.
- `source_type` (String) How the RBAC Group was created: `"direct"` for groups created directly (for example, in the organization's admin settings), `"scim"` for groups provisioned by the identity provider.
Available values: "direct", "scim".
- `updated_at` (String) RFC 3339 timestamp of when the RBAC Group was last updated.
