---
# generated by https://github.com/hashicorp/terraform-plugin-docs
page_title: "anthropic_rbac_groups Data Source - Anthropic"
subcategory: ""
description: |-
  
---

# anthropic_rbac_groups (Data Source)





<!-- schema generated by tfplugindocs -->
## Schema

### Optional

- `max_items` (Number) Maximum number of items to fetch. If unset or 0, all items are fetched.

### Read-Only

- `items` (Attributes List) The items returned by the data source (see [below for nested schema](#nestedatt--items))

<a id="nestedatt--items"></a>
### Nested Schema for `items`

Read-Only:

- `created_at` (String) RFC 3339 timestamp of when the RBAC Group was created.
- `id` (String) ID of the RBAC Group.
- `name` (String) Name of the RBAC Group. Not uniqueness-enforced.
- `role_ids` (List of String) RBAC Role IDs attached to this RBAC Group. Role attachment is managed in the admin settings and is read-only on this API. `null` means role data was temporarily unavailable — retry to distinguish from an empty list.
- `source_type` (String) How the RBAC Group was created: `"direct"` for groups created directly (for example, in the organization's admin settings), `"scim"` for groups provisioned by the identity provider.
Available values: "direct", "scim".
- `updated_at` (String) RFC 3339 timestamp of when the RBAC Group was last updated.
