---
# generated by https://github.com/hashicorp/terraform-plugin-docs
page_title: "anthropic_rbac_role Data Source - Anthropic"
subcategory: ""
description: |-
  
---

# anthropic_rbac_role (Data Source)





<!-- schema generated by tfplugindocs -->
## Schema

### Required

- `rbac_role_id` (String) ID of the RBAC Role.

### Read-Only

- `created_at` (String) RFC 3339 datetime string indicating when the RBAC Role was created.
- `display_name` (String) Name of the RBAC Role. For a built-in role, this is Anthropic's name for the access that the role grants. Anthropic may change this name, so to keep a lasting reference to a role, store its `id`.
- `id` (String) ID of the RBAC Role.
- `source` (Attributes) Whether the RBAC Role is built-in or custom. More values of `type` may be added, so do not treat every role that is not `built_in` as `custom`. (see [below for nested schema](#nestedatt--source))
- `updated_at` (String) RFC 3339 datetime string indicating when the RBAC Role was last updated.

<a id="nestedatt--source"></a>
### Nested Schema for `source`

Read-Only:

- `built_in` (Attributes) Anthropic provisions the RBAC Role, and the organization's administrators cannot change or delete it. (see [below for nested schema](#nestedatt--source--built_in))
- `custom` (Attributes) The organization's administrators can change and delete the RBAC Role. (see [below for nested schema](#nestedatt--source--custom))

<a id="nestedatt--source--built_in"></a>
### Nested Schema for `source.built_in`


<a id="nestedatt--source--custom"></a>
### Nested Schema for `source.custom`
