---
# generated by https://github.com/hashicorp/terraform-plugin-docs
page_title: "anthropic_rbac_role_permissions Data Source - Anthropic"
subcategory: ""
description: |-
  
---

# anthropic_rbac_role_permissions (Data Source)





<!-- schema generated by tfplugindocs -->
## Schema

### Required

- `rbac_role_id` (String) ID of the RBAC Role.

### Optional

- `max_items` (Number) Maximum number of items to fetch. If unset or 0, all items are fetched.

### Read-Only

- `items` (Attributes List) The items returned by the data source (see [below for nested schema](#nestedatt--items))

<a id="nestedatt--items"></a>
### Nested Schema for `items`

Read-Only:

- `action` (String) Action the permission grants on the resource.

The vocabulary follows the resource: an `organization` grant carries a
product-feature entitlement (for example `chat`), an admin-panel
permission entitlement (`permission_*`), or a blanket capability-access
mode — `capability_access_all` grants every product-feature entitlement
except `inference_hooks_inspection`, which a role holds only through its
own row, and `capability_access_all_ga` grants the subset of those for
stable features as it stands at permission-check time; neither mode grants
model-access entitlements. A consumer enumerating a role's per-feature grants should
treat a blanket row as granting every product-feature entitlement it
covers, or it will under-report the role's effective access. A `connector_tool` grant carries
a tool-access action (`use` or `always_allow`); a `connector_scope` grant
carries the scope action `grant` (the role may receive the named OAuth
scope when tokens are minted for the connector); `connector` and
`all_connectors` grants carry a tool-access action, the scope action, or
an authentication-method action (`interactive` or `managed`).
- `resource` (Attributes) What the permission applies to.

A tagged union: `type` names the kind of resource and determines which
identifier fields are present. (see [below for nested schema](#nestedatt--items--resource))

<a id="nestedatt--items--resource"></a>
### Nested Schema for `items.resource`

Read-Only:

- `all_connectors` (Attributes) Kind of resource the permission applies to. (see [below for nested schema](#nestedatt--items--resource--all_connectors))
- `connector` (Attributes) Kind of resource the permission applies to. (see [below for nested schema](#nestedatt--items--resource--connector))
- `connector_scope` (Attributes) Kind of resource the permission applies to. (see [below for nested schema](#nestedatt--items--resource--connector_scope))
- `connector_tool` (Attributes) Kind of resource the permission applies to. (see [below for nested schema](#nestedatt--items--resource--connector_tool))
- `organization` (Attributes) Kind of resource the permission applies to. (see [below for nested schema](#nestedatt--items--resource--organization))

<a id="nestedatt--items--resource--all_connectors"></a>
### Nested Schema for `items.resource.all_connectors`


<a id="nestedatt--items--resource--connector"></a>
### Nested Schema for `items.resource.connector`

Read-Only:

- `connector_id` (String) ID of the connector the permission applies to.


<a id="nestedatt--items--resource--connector_scope"></a>
### Nested Schema for `items.resource.connector_scope`

Read-Only:

- `connector_id` (String) ID of the connector the permission applies to.
- `scope` (String) OAuth scope the permission names — the role may receive this scope when
tokens are minted for the connector.

Subject to the same encoding rule as `tool_name`: a scope containing
characters outside `[a-zA-Z0-9_-]` (or colliding with a reserved form)
appears server-encoded in a stable `{prefix}_{32-hex}` form. OAuth
scopes routinely contain `:` and `/`, so most appear encoded.


<a id="nestedatt--items--resource--connector_tool"></a>
### Nested Schema for `items.resource.connector_tool`

Read-Only:

- `connector_id` (String) ID of the connector the permission applies to.
- `tool_name` (String) Published name of the connector tool the permission applies to.

When the published name contains characters outside `[a-zA-Z0-9_-]` (or
collides with a reserved form), it is server-encoded into a stable
`{prefix}_{32-hex}` form — a shortened readable prefix of the name plus
a hash — from which the published name is not recoverable.


<a id="nestedatt--items--resource--organization"></a>
### Nested Schema for `items.resource.organization`

Read-Only:

- `organization_id` (String) UUID of the organization the permission applies to.
