---
# generated by https://github.com/hashicorp/terraform-plugin-docs
page_title: "anthropic_rbac_roles Data Source - Anthropic"
subcategory: ""
description: |-
  
---

# anthropic_rbac_roles (Data Source)





<!-- schema generated by tfplugindocs -->
## Schema

### Optional

- `max_items` (Number) Maximum number of items to fetch. If unset or 0, all items are fetched.

### Read-Only

- `items` (Attributes List) The items returned by the data source (see [below for nested schema](#nestedatt--items))

<a id="nestedatt--items"></a>
### Nested Schema for `items`

Read-Only:

- `created_at` (String) RFC 3339 datetime string indicating when the RBAC Role was created.
- `display_name` (String) Name of the RBAC Role. For a built-in role, this is Anthropic's name for the access that the role grants. Anthropic may change this name, so to keep a lasting reference to a role, store its `id`.
- `id` (String) ID of the RBAC Role.
- `source` (Attributes) Whether the RBAC Role is built-in or custom. More values of `type` may be added, so do not treat every role that is not `built_in` as `custom`. (see [below for nested schema](#nestedatt--items--source))
- `updated_at` (String) RFC 3339 datetime string indicating when the RBAC Role was last updated.

<a id="nestedatt--items--source"></a>
### Nested Schema for `items.source`

Read-Only:

- `built_in` (Attributes) Anthropic provisions the RBAC Role, and the organization's administrators cannot change or delete it. (see [below for nested schema](#nestedatt--items--source--built_in))
- `custom` (Attributes) The organization's administrators can change and delete the RBAC Role. (see [below for nested schema](#nestedatt--items--source--custom))

<a id="nestedatt--items--source--built_in"></a>
### Nested Schema for `items.source.built_in`


<a id="nestedatt--items--source--custom"></a>
### Nested Schema for `items.source.custom`
