---
# generated by https://github.com/hashicorp/terraform-plugin-docs
page_title: "anthropic_service_account Data Source - Anthropic"
subcategory: ""
description: |-
  Named non-human identity within the caller's organization.
  A service account is a pure identity: name + org. Authorization lives on
  whatever references it (federation rules).
---

# anthropic_service_account (Data Source)

Named non-human identity within the caller's organization.

A service account is a pure identity: name + org. Authorization lives on
whatever references it (federation rules).



<!-- schema generated by tfplugindocs -->
## Schema

### Required

- `service_account_id` (String) ID of the service account.

### Read-Only

- `archived_at` (String) If set, this service account is archived.
- `archived_by_actor_id` (String) Tagged ID (`user_`/`svac_`) of the actor that archived this service account.
- `created_at` (String) When this service account was created.
- `created_by_actor_id` (String) Tagged ID (`user_`/`svac_`) of the actor that created this service account.
- `description` (String) Optional free-text description.
- `id` (String) ID of the service account.
- `name` (String) Admin-chosen slug identifier.
- `organization_role` (String) Org-level role. A token with `org:admin` scope can do only what the service account's roles allow. Rules granting `org:admin` are managed in the Console.
Available values: "admin", "developer".
- `updated_at` (String) When this service account was last updated.
- `updated_by_actor_id` (String) Tagged ID (`user_`/`svac_`) of the actor that last updated this service account.
