---
# generated by https://github.com/hashicorp/terraform-plugin-docs
page_title: "anthropic_service_accounts Data Source - Anthropic"
subcategory: ""
description: |-
  
---

# anthropic_service_accounts (Data Source)





<!-- schema generated by tfplugindocs -->
## Schema

### Optional

- `include_archived` (Boolean) Include archived resources. Defaults to false.
- `max_items` (Number) Maximum number of items to fetch. If unset or 0, all items are fetched.

### Read-Only

- `items` (Attributes List) The items returned by the data source (see [below for nested schema](#nestedatt--items))

<a id="nestedatt--items"></a>
### Nested Schema for `items`

Read-Only:

- `archived_at` (String) If set, this service account is archived.
- `archived_by_actor_id` (String) Tagged ID (`user_`/`svac_`) of the actor that archived this service account.
- `created_at` (String) When this service account was created.
- `created_by_actor_id` (String) Tagged ID (`user_`/`svac_`) of the actor that created this service account.
- `description` (String) Optional free-text description.
- `id` (String) Tagged ID of the service account.
- `name` (String) Admin-chosen slug identifier.
- `organization_role` (String) Org-level role. A token with `org:admin` scope can do only what the service account's roles allow. Rules granting `org:admin` are managed in the Console.
Available values: "admin", "developer".
- `updated_at` (String) When this service account was last updated.
- `updated_by_actor_id` (String) Tagged ID (`user_`/`svac_`) of the actor that last updated this service account.
