---
# generated by https://github.com/hashicorp/terraform-plugin-docs
page_title: "anthropic_skill Data Source - Anthropic"
subcategory: ""
description: |-
  
---

# anthropic_skill (Data Source)





<!-- schema generated by tfplugindocs -->
## Schema

### Optional

- `find_one_by` (Attributes) (see [below for nested schema](#nestedatt--find_one_by))
- `skill_id` (String) Unique identifier for the skill.

The format and length of IDs may change over time.

### Read-Only

- `created_at` (String) ISO 8601 timestamp of when the skill was created.
- `display_name` (String) Human-readable, single-line label for the Skill. Maximum 255 characters.
Always set: derived from the SKILL.md frontmatter `name` when omitted at
creation. Not unique.
- `id` (String) Unique identifier for the skill.

The format and length of IDs may change over time.
- `latest_version_id` (String) ID of the newest Skill Version — what `latest` references resolve to. Always set: a Skill holds at least one version.
- `source` (Attributes) Where the Skill comes from.

Possible values:
* `"custom"`: authored by the platform user; private to their workspace
* `"anthropic"`: published by Anthropic; shared and read-only
* `"anthropic_example"`: Anthropic-published sample Skill
* `"plugin"`: resolved from an installed plugin (see [below for nested schema](#nestedatt--source))
- `updated_at` (String) ISO 8601 timestamp of when the skill was last updated.

<a id="nestedatt--find_one_by"></a>
### Nested Schema for `find_one_by`

Optional:

- `source` (String) Filter skills by source.

If provided, only skills from the specified source will be returned:
* `"custom"`: only return user-created skills
* `"anthropic"`: only return Anthropic-created skills


<a id="nestedatt--source"></a>
### Nested Schema for `source`

Read-Only:

- `type` (String) Where the Skill comes from.

Possible values:
* `"custom"`: authored by the platform user; private to their workspace
* `"anthropic"`: published by Anthropic; shared and read-only
* `"anthropic_example"`: Anthropic-published sample Skill
* `"plugin"`: resolved from an installed plugin
Available values: "custom", "anthropic", "anthropic_example", "plugin".
