---
# generated by https://github.com/hashicorp/terraform-plugin-docs
page_title: "anthropic_skills Data Source - Anthropic"
subcategory: ""
description: |-
  
---

# anthropic_skills (Data Source)





<!-- schema generated by tfplugindocs -->
## Schema

### Optional

- `max_items` (Number) Maximum number of items to fetch. If unset or 0, all items are fetched.
- `source` (String) Filter skills by source.

If provided, only skills from the specified source will be returned:
* `"custom"`: only return user-created skills
* `"anthropic"`: only return Anthropic-created skills

### Read-Only

- `items` (Attributes List) The items returned by the data source (see [below for nested schema](#nestedatt--items))

<a id="nestedatt--items"></a>
### Nested Schema for `items`

Read-Only:

- `created_at` (String) ISO 8601 timestamp of when the skill was created.
- `display_name` (String) Human-readable, single-line label for the Skill. Maximum 255 characters.
Always set: derived from the SKILL.md frontmatter `name` when omitted at
creation. Not unique.
- `id` (String) Unique identifier for the skill.

The format and length of IDs may change over time.
- `latest_version_id` (String) ID of the newest Skill Version — what `latest` references resolve to. Always set: a Skill holds at least one version.
- `source` (Attributes) Where the Skill comes from.

Possible values:
* `"custom"`: authored by the platform user; private to their workspace
* `"anthropic"`: published by Anthropic; shared and read-only
* `"anthropic_example"`: Anthropic-published sample Skill
* `"plugin"`: resolved from an installed plugin (see [below for nested schema](#nestedatt--items--source))
- `updated_at` (String) ISO 8601 timestamp of when the skill was last updated.

<a id="nestedatt--items--source"></a>
### Nested Schema for `items.source`

Read-Only:

- `type` (String) Where the Skill comes from.

Possible values:
* `"custom"`: authored by the platform user; private to their workspace
* `"anthropic"`: published by Anthropic; shared and read-only
* `"anthropic_example"`: Anthropic-published sample Skill
* `"plugin"`: resolved from an installed plugin
Available values: "custom", "anthropic", "anthropic_example", "plugin".
