---
# generated by https://github.com/hashicorp/terraform-plugin-docs
page_title: "anthropic_telemetry_destination Data Source - Anthropic"
subcategory: ""
description: |-
  An OpenTelemetry destination: an OTLP/HTTP endpoint, the request headers sent with every delivery to it, what the exported spans contain, and which workspaces it covers. A destination belongs to an organization. A workspace's spans go to every enabled destination that covers it.
---

# anthropic_telemetry_destination (Data Source)

An OpenTelemetry destination: an OTLP/HTTP endpoint, the request headers sent with every delivery to it, what the exported spans contain, and which workspaces it covers. A destination belongs to an organization. A workspace's spans go to every enabled destination that covers it.



<!-- schema generated by tfplugindocs -->
## Schema

### Required

- `destination_id` (String) ID of the destination (`tdst_...`).

### Read-Only

- `created_at` (String) Time the destination was created.
- `delivery_health` (Attributes) The most recent delivery results for this destination. (see [below for nested schema](#nestedatt--delivery_health))
- `display_name` (String) Human-readable name for the destination. Null when none was set.
- `endpoint_url` (String) The base URL of the destination's OTLP/HTTP endpoint, exactly as registered.

The API appends the per-signal path, such as `/v1/traces`, on delivery, unless `traces.endpoint_url` is set.
- `header_names` (List of String) Names of the registered request headers. Header values are write-only and are never returned.
- `id` (String) ID of the destination (`tdst_...`).
- `state` (Attributes) Whether the destination receives deliveries.

Terraform does not change `state`. To enable a destination again after the API disables it, use the Console or the API. `terraform apply -replace` also gives an enabled destination, but it deletes the old one first, so export stops if the API refuses the new one. (see [below for nested schema](#nestedatt--state))
- `traces` (Attributes) The destination's settings for the traces it receives. (see [below for nested schema](#nestedatt--traces))
- `updated_at` (String) Time of the last change to the destination's configuration or state. Changes to `delivery_health` don't change it.

An update that sets a header value always changes it, even when the value is the same as before. Adding or removing a single workspace on the destination's list doesn't change it. An update that changes the list does.
- `workspaces` (Attributes) Which of the organization's workspaces the destination covers. (see [below for nested schema](#nestedatt--workspaces))

<a id="nestedatt--delivery_health"></a>
### Nested Schema for `delivery_health`

Read-Only:

- `traces` (Attributes) The most recent results of the deliveries of spans to this destination. (see [below for nested schema](#nestedatt--delivery_health--traces))

<a id="nestedatt--delivery_health--traces"></a>
### Nested Schema for `delivery_health.traces`

Read-Only:

- `last_error` (String) A message that describes the most recent failed delivery to the destination, or `null` if no delivery has failed yet.

Examples are `temporary DNS failure`, `TLS failure`, `timeout`, `connection failure`, `invalid address`, `HTTP error (status 503)`, and `redirect (status 301)`. The message is `invalid address` both for a hostname that doesn't exist and for an address that isn't publicly routable. It never contains the endpoint's response body, a header value, a network address, or TLS details.

`last_error` and `last_error_at` always change together. A later successful delivery doesn't clear them. If `last_success_at` is later than `last_error_at`, a delivery has succeeded since this failure.

See the [OpenTelemetry export guide](https://platform.claude.com/docs/en/manage-claude/opentelemetry/api#delivery-errors) to learn the likely cause of each error.
- `last_error_at` (String) Time of the failure that `last_error` describes. Changes together with `last_error`. Null until a delivery first fails.
- `last_success_at` (String) Time of the most recent successful delivery to the destination, or `null` if no delivery has succeeded yet.



<a id="nestedatt--state"></a>
### Nested Schema for `state`

Read-Only:

- `disabled` (Attributes) (see [below for nested schema](#nestedatt--state--disabled))
- `enabled` (Attributes) (see [below for nested schema](#nestedatt--state--enabled))

<a id="nestedatt--state--disabled"></a>
### Nested Schema for `state.disabled`

Read-Only:

- `reason` (Attributes) Whether a caller or the API disabled the destination and, when the API did, why. Read-only. (see [below for nested schema](#nestedatt--state--disabled--reason))

<a id="nestedatt--state--disabled--reason"></a>
### Nested Schema for `state.disabled.reason`

Read-Only:

- `caller` (Attributes) (see [below for nested schema](#nestedatt--state--disabled--reason--caller))
- `invalid_address` (Attributes) (see [below for nested schema](#nestedatt--state--disabled--reason--invalid_address))
- `redirect` (Attributes) (see [below for nested schema](#nestedatt--state--disabled--reason--redirect))
- `sustained_failure` (Attributes) (see [below for nested schema](#nestedatt--state--disabled--reason--sustained_failure))

<a id="nestedatt--state--disabled--reason--caller"></a>
### Nested Schema for `state.disabled.reason.caller`


<a id="nestedatt--state--disabled--reason--invalid_address"></a>
### Nested Schema for `state.disabled.reason.invalid_address`


<a id="nestedatt--state--disabled--reason--redirect"></a>
### Nested Schema for `state.disabled.reason.redirect`


<a id="nestedatt--state--disabled--reason--sustained_failure"></a>
### Nested Schema for `state.disabled.reason.sustained_failure`




<a id="nestedatt--state--enabled"></a>
### Nested Schema for `state.enabled`



<a id="nestedatt--traces"></a>
### Nested Schema for `traces`

Read-Only:

- `content_mode` (String) What the exported spans contain.
Available values: "metadata_only", "content".
- `enabled` (Boolean) Whether the destination receives traces. A destination whose `enabled` is false keeps its other settings.
- `endpoint_url` (String) The full URL that the API posts traces to, exactly as registered, or `null` if the destination doesn't have one.

When it is `null`, the API posts traces to the destination's `endpoint_url` with `/v1/traces` appended.
- `max_content_bytes` (Number) The most bytes of content that one exported span can contain, or `null` if only the API's maximum applies.

Content means model prompts and responses, and tool inputs and outputs. The API shortens longer content to this size before it delivers the span. A destination whose `content_mode` is `metadata_only` keeps this value. It applies once `content_mode` is `content`.


<a id="nestedatt--workspaces"></a>
### Nested Schema for `workspaces`

Read-Only:

- `all` (Attributes) (see [below for nested schema](#nestedatt--workspaces--all))
- `exclude` (Attributes) (see [below for nested schema](#nestedatt--workspaces--exclude))
- `include` (Attributes) (see [below for nested schema](#nestedatt--workspaces--include))

<a id="nestedatt--workspaces--all"></a>
### Nested Schema for `workspaces.all`


<a id="nestedatt--workspaces--exclude"></a>
### Nested Schema for `workspaces.exclude`


<a id="nestedatt--workspaces--include"></a>
### Nested Schema for `workspaces.include`
