---
# generated by https://github.com/hashicorp/terraform-plugin-docs
page_title: "anthropic_telemetry_destinations Data Source - Anthropic"
subcategory: ""
description: |-
  
---

# anthropic_telemetry_destinations (Data Source)





<!-- schema generated by tfplugindocs -->
## Schema

### Optional

- `max_items` (Number) Maximum number of items to fetch. If unset or 0, all items are fetched.
- `workspace_ids` (List of String) Return only the destinations that cover at least one of these workspaces (`wrkspc_...`).

Send at most 100 IDs, as `workspace_ids[]`. A destination covers a workspace when its `workspaces.type` is `all`, when its `include` list has the workspace, or when its `exclude` list doesn't have it. Destinations in either state can match. An ID that isn't the ID of one of the organization's workspaces doesn't match any destination, not even one whose type is `all`.
An empty list matches nothing.

### Read-Only

- `items` (Attributes List) The items returned by the data source (see [below for nested schema](#nestedatt--items))

<a id="nestedatt--items"></a>
### Nested Schema for `items`

Read-Only:

- `created_at` (String) Time the destination was created.
- `delivery_health` (Attributes) The most recent delivery results for this destination. (see [below for nested schema](#nestedatt--items--delivery_health))
- `display_name` (String) Human-readable name for the destination. Null when none was set.
- `endpoint_url` (String) The base URL of the destination's OTLP/HTTP endpoint, exactly as registered.

The API appends the per-signal path, such as `/v1/traces`, on delivery, unless `traces.endpoint_url` is set.
- `header_names` (List of String) Names of the registered request headers. Header values are write-only and are never returned.
- `id` (String) The unique ID of the destination (`tdst_...`).
- `state` (Attributes) Whether the destination receives deliveries.

Terraform does not change `state`. To enable a destination again after the API disables it, use the Console or the API. `terraform apply -replace` also gives an enabled destination, but it deletes the old one first, so export stops if the API refuses the new one. (see [below for nested schema](#nestedatt--items--state))
- `traces` (Attributes) The destination's settings for the traces it receives. (see [below for nested schema](#nestedatt--items--traces))
- `updated_at` (String) Time of the last change to the destination's configuration or state. Changes to `delivery_health` don't change it.

An update that sets a header value always changes it, even when the value is the same as before. Adding or removing a single workspace on the destination's list doesn't change it. An update that changes the list does.
- `workspaces` (Attributes) Which of the organization's workspaces the destination covers. (see [below for nested schema](#nestedatt--items--workspaces))

<a id="nestedatt--items--delivery_health"></a>
### Nested Schema for `items.delivery_health`

Read-Only:

- `traces` (Attributes) The most recent results of the deliveries of spans to this destination. (see [below for nested schema](#nestedatt--items--delivery_health--traces))

<a id="nestedatt--items--delivery_health--traces"></a>
### Nested Schema for `items.delivery_health.traces`

Read-Only:

- `last_error` (String) A message that describes the most recent failed delivery to the destination, or `null` if no delivery has failed yet.

Examples are `temporary DNS failure`, `TLS failure`, `timeout`, `connection failure`, `invalid address`, `HTTP error (status 503)`, and `redirect (status 301)`. The message is `invalid address` both for a hostname that doesn't exist and for an address that isn't publicly routable. It never contains the endpoint's response body, a header value, a network address, or TLS details.

`last_error` and `last_error_at` always change together. A later successful delivery doesn't clear them. If `last_success_at` is later than `last_error_at`, a delivery has succeeded since this failure.

See the [OpenTelemetry export guide](https://platform.claude.com/docs/en/manage-claude/opentelemetry/api#delivery-errors) to learn the likely cause of each error.
- `last_error_at` (String) Time of the failure that `last_error` describes. Changes together with `last_error`. Null until a delivery first fails.
- `last_success_at` (String) Time of the most recent successful delivery to the destination, or `null` if no delivery has succeeded yet.



<a id="nestedatt--items--state"></a>
### Nested Schema for `items.state`

Read-Only:

- `disabled` (Attributes) (see [below for nested schema](#nestedatt--items--state--disabled))
- `enabled` (Attributes) (see [below for nested schema](#nestedatt--items--state--enabled))

<a id="nestedatt--items--state--disabled"></a>
### Nested Schema for `items.state.disabled`

Read-Only:

- `reason` (Attributes) Whether a caller or the API disabled the destination and, when the API did, why. Read-only. (see [below for nested schema](#nestedatt--items--state--disabled--reason))

<a id="nestedatt--items--state--disabled--reason"></a>
### Nested Schema for `items.state.disabled.reason`

Read-Only:

- `caller` (Attributes) (see [below for nested schema](#nestedatt--items--state--disabled--reason--caller))
- `invalid_address` (Attributes) (see [below for nested schema](#nestedatt--items--state--disabled--reason--invalid_address))
- `redirect` (Attributes) (see [below for nested schema](#nestedatt--items--state--disabled--reason--redirect))
- `sustained_failure` (Attributes) (see [below for nested schema](#nestedatt--items--state--disabled--reason--sustained_failure))

<a id="nestedatt--items--state--disabled--reason--caller"></a>
### Nested Schema for `items.state.disabled.reason.caller`


<a id="nestedatt--items--state--disabled--reason--invalid_address"></a>
### Nested Schema for `items.state.disabled.reason.invalid_address`


<a id="nestedatt--items--state--disabled--reason--redirect"></a>
### Nested Schema for `items.state.disabled.reason.redirect`


<a id="nestedatt--items--state--disabled--reason--sustained_failure"></a>
### Nested Schema for `items.state.disabled.reason.sustained_failure`




<a id="nestedatt--items--state--enabled"></a>
### Nested Schema for `items.state.enabled`



<a id="nestedatt--items--traces"></a>
### Nested Schema for `items.traces`

Read-Only:

- `content_mode` (String) What the exported spans contain.
Available values: "metadata_only", "content".
- `enabled` (Boolean) Whether the destination receives traces. A destination whose `enabled` is false keeps its other settings.
- `endpoint_url` (String) The full URL that the API posts traces to, exactly as registered, or `null` if the destination doesn't have one.

When it is `null`, the API posts traces to the destination's `endpoint_url` with `/v1/traces` appended.
- `max_content_bytes` (Number) The most bytes of content that one exported span can contain, or `null` if only the API's maximum applies.

Content means model prompts and responses, and tool inputs and outputs. The API shortens longer content to this size before it delivers the span. A destination whose `content_mode` is `metadata_only` keeps this value. It applies once `content_mode` is `content`.


<a id="nestedatt--items--workspaces"></a>
### Nested Schema for `items.workspaces`

Read-Only:

- `all` (Attributes) (see [below for nested schema](#nestedatt--items--workspaces--all))
- `exclude` (Attributes) (see [below for nested schema](#nestedatt--items--workspaces--exclude))
- `include` (Attributes) (see [below for nested schema](#nestedatt--items--workspaces--include))

<a id="nestedatt--items--workspaces--all"></a>
### Nested Schema for `items.workspaces.all`


<a id="nestedatt--items--workspaces--exclude"></a>
### Nested Schema for `items.workspaces.exclude`


<a id="nestedatt--items--workspaces--include"></a>
### Nested Schema for `items.workspaces.include`
