---
# generated by https://github.com/hashicorp/terraform-plugin-docs
page_title: "anthropic_workspace Data Source - Anthropic"
subcategory: ""
description: |-
  
---

# anthropic_workspace (Data Source)





<!-- schema generated by tfplugindocs -->
## Schema

### Required

- `workspace_id` (String) ID of the Workspace.

### Read-Only

- `archived_at` (String) RFC 3339 datetime string indicating when the Workspace was archived, or `null` if the Workspace is not archived.
- `compartment_id` (String) Identifier for this Workspace's encryption compartment. When you configure an
AWS KMS customer-managed encryption key (CMEK) that isn't bound to a user
profile, reference this value in your KMS key-policy condition so the key is
scoped to this compartment. On GCP and Azure, Anthropic enforces the compartment
binding automatically; you do not need to reference this value in your key
configuration. See the CMEK integration guide for the required key
configuration; unless your organization is on Claude Platform on AWS, it
includes a separate value used during key validation. On Claude Platform on AWS
there is no separate validation value: your organization's own key is validated
against this Workspace's own value when it is attached, so if its key policy
uses the compartment condition, add this value to it before attaching the key.
- `created_at` (String) RFC 3339 datetime string indicating when the Workspace was created.
- `data_residency` (Attributes) Data residency configuration. (see [below for nested schema](#nestedatt--data_residency))
- `display_color` (String) Hex color code representing the Workspace in the Anthropic Console.
- `external_key_id` (String) ID of the customer-managed encryption key (CMEK) configuration to use for this
Workspace. Setting this field requires CMEK to be enabled for your
organization. When set, data stored for this Workspace is encrypted with the
referenced key. Create key configurations with the External Keys API. On
Claude Platform on AWS the value for an AWS KMS key is the key's ARN, and your
organization's own key must be a single-Region key in the same Region as the
Workspace. If that key is outside the Workspace's AWS account, it can be attached
only by updating an active Workspace. On that platform the key is validated
against this Workspace when it is attached, so a key-policy problem is reported
as an error on this request. This field is write-once: once a key is attached to
a Workspace it cannot be detached or replaced. To rotate key material, rotate
the underlying key on your cloud KMS; the `external_key_id` stays the same.
- `id` (String) ID of the Workspace.
- `name` (String) Name of the Workspace.
- `tags` (Map of String) User-defined tags as string key-value pairs. Keys may not begin with `anthropic`.
- `user_profile_id` (String) ID of the user profile attached to the Workspace, or null if it has none. Every inference request through a Workspace that has a user profile must name that profile.

<a id="nestedatt--data_residency"></a>
### Nested Schema for `data_residency`

Read-Only:

- `allowed_inference_geos` (List of String) Permitted inference geo values. 'unrestricted' means all geos are allowed.
Here the API value "unrestricted" is the one-element list `["unrestricted"]`.
- `default_inference_geo` (String) Default inference geo applied when requests omit the parameter.
Available values: "global", "us".
- `workspace_geo` (String) Geographic region for workspace data storage. Immutable after creation.
Available values: "us".
