---
# generated by https://github.com/hashicorp/terraform-plugin-docs
page_title: "anthropic_workspace_rate_limits Data Source - Anthropic"
subcategory: ""
description: |-
  
---

# anthropic_workspace_rate_limits (Data Source)





<!-- schema generated by tfplugindocs -->
## Schema

### Required

- `workspace_id` (String) The ID of the workspace.

### Optional

- `group_type` (String) Filter by group type.
Available values: "batch", "files", "model_group", "skills", "token_count", "web_search".
- `include_inherited` (Boolean) Also list the limiter values the workspace inherits from the organization, including groups with no workspace-level override.
- `max_items` (Number) Maximum number of items to fetch. If unset or 0, all items are fetched.

### Read-Only

- `items` (Attributes List) The items returned by the data source (see [below for nested schema](#nestedatt--items))

<a id="nestedatt--items"></a>
### Nested Schema for `items`

Read-Only:

- `group` (Attributes) The rate-limit group this entry's limits apply to. (see [below for nested schema](#nestedatt--items--group))
- `limits` (Attributes List) The workspace's limiter values for this group. By default only the limiter types with a workspace-level override are listed. With `include_inherited` set to `true`, the limiter types the workspace inherits from the organization are listed too, each marked by `source`. (see [below for nested schema](#nestedatt--items--limits))
- `models` (List of String) Model names this entry's limits apply to, including aliases. `null` when `group.type` is not `"model_group"`. The list covers the models this workspace has access to, so it can differ between workspaces.
- `rate_limit_id` (String) The `id` of the organization's RateLimit entry this entry applies to.
- `workspace_id` (String) ID of the Workspace this entry applies to.

<a id="nestedatt--items--group"></a>
### Nested Schema for `items.group`

Read-Only:

- `batch` (Attributes) Always `batch`: the Message Batches API. (see [below for nested schema](#nestedatt--items--group--batch))
- `files` (Attributes) Always `files`: the Files API. (see [below for nested schema](#nestedatt--items--group--files))
- `model_group` (Attributes) Always `model_group`: a family of models. (see [below for nested schema](#nestedatt--items--group--model_group))
- `skills` (Attributes) Always `skills`: the Skills API. (see [below for nested schema](#nestedatt--items--group--skills))
- `token_count` (Attributes) Always `token_count`: the Token Count API. (see [below for nested schema](#nestedatt--items--group--token_count))
- `web_search` (Attributes) Always `web_search`: the Messages API web search tool. (see [below for nested schema](#nestedatt--items--group--web_search))

<a id="nestedatt--items--group--batch"></a>
### Nested Schema for `items.group.batch`

Read-Only:

- `id` (String) Opaque identifier of the rate-limit group (for example, `rlg_01VPTCmyiu5ZLsWkcxYG2pY8`). It is the same in every organization and never changes, unlike the entry's own identifier, which differs per organization.


<a id="nestedatt--items--group--files"></a>
### Nested Schema for `items.group.files`

Read-Only:

- `id` (String) Opaque identifier of the rate-limit group (for example, `rlg_01VPTCmyiu5ZLsWkcxYG2pY8`). It is the same in every organization and never changes, unlike the entry's own identifier, which differs per organization.


<a id="nestedatt--items--group--model_group"></a>
### Nested Schema for `items.group.model_group`

Read-Only:

- `display_name` (String) Human-readable name of the model group (for example, `Claude Sonnet 4.x`). For display only; it may change.
- `id` (String) Opaque identifier of the rate-limit group (for example, `rlg_01VPTCmyiu5ZLsWkcxYG2pY8`). It is the same in every organization and never changes, unlike the entry's own identifier, which differs per organization.


<a id="nestedatt--items--group--skills"></a>
### Nested Schema for `items.group.skills`

Read-Only:

- `id` (String) Opaque identifier of the rate-limit group (for example, `rlg_01VPTCmyiu5ZLsWkcxYG2pY8`). It is the same in every organization and never changes, unlike the entry's own identifier, which differs per organization.


<a id="nestedatt--items--group--token_count"></a>
### Nested Schema for `items.group.token_count`

Read-Only:

- `id` (String) Opaque identifier of the rate-limit group (for example, `rlg_01VPTCmyiu5ZLsWkcxYG2pY8`). It is the same in every organization and never changes, unlike the entry's own identifier, which differs per organization.


<a id="nestedatt--items--group--web_search"></a>
### Nested Schema for `items.group.web_search`

Read-Only:

- `id` (String) Opaque identifier of the rate-limit group (for example, `rlg_01VPTCmyiu5ZLsWkcxYG2pY8`). It is the same in every organization and never changes, unlike the entry's own identifier, which differs per organization.



<a id="nestedatt--items--limits"></a>
### Nested Schema for `items.limits`

Read-Only:

- `org_limit` (Number) The organization-level value for the same limiter type, for reference. `null` when the organization has no limit configured for this limiter type.
- `source` (Attributes) Where `value` comes from. `organization` values are listed only when `include_inherited` is `true`, and then `value` equals `org_limit`. (see [below for nested schema](#nestedatt--items--limits--source))
- `type` (String) The limiter type (for example, `requests_per_minute` or `input_tokens_per_minute_cache_aware`).
- `value` (Number) The workspace's value for this limiter type: the workspace-level override when `source.type` is `workspace`, otherwise the organization's value.

<a id="nestedatt--items--limits--source"></a>
### Nested Schema for `items.limits.source`

Read-Only:

- `organization` (Attributes) Always `organization`: no workspace-level override is stored, so the organization's value applies. (see [below for nested schema](#nestedatt--items--limits--source--organization))
- `workspace` (Attributes) Always `workspace`: a workspace-level override is stored. (see [below for nested schema](#nestedatt--items--limits--source--workspace))

<a id="nestedatt--items--limits--source--organization"></a>
### Nested Schema for `items.limits.source.organization`


<a id="nestedatt--items--limits--source--workspace"></a>
### Nested Schema for `items.limits.source.workspace`
