---
# generated by https://github.com/hashicorp/terraform-plugin-docs
page_title: "anthropic_workspaces Data Source - Anthropic"
subcategory: ""
description: |-
  
---

# anthropic_workspaces (Data Source)





<!-- schema generated by tfplugindocs -->
## Schema

### Optional

- `ids` (List of String) Only the Workspaces with these IDs, at most 100. `include_archived` and `include_default` still apply, and IDs of Workspaces the caller can't list are left out.
An empty list matches nothing.
- `include_archived` (Boolean) Whether to include Workspaces that have been archived in the response
- `include_default` (Boolean) Whether to include the organization's default Workspace in the response
- `max_items` (Number) Maximum number of items to fetch. If unset or 0, all items are fetched.
- `user_profile_ids` (List of String) Only the Workspaces with one of these user profiles (`uprof_...`) attached. At most 10 IDs. `before_id` isn't accepted with this filter; page forward with `after_id`.
An empty list matches nothing.

### Read-Only

- `items` (Attributes List) The items returned by the data source (see [below for nested schema](#nestedatt--items))

<a id="nestedatt--items"></a>
### Nested Schema for `items`

Read-Only:

- `archived_at` (String) RFC 3339 datetime string indicating when the Workspace was archived, or `null` if the Workspace is not archived.
- `compartment_id` (String) Identifier for this Workspace's encryption compartment. When you configure an
AWS KMS customer-managed encryption key (CMEK) that isn't bound to a user
profile, reference this value in your KMS key-policy condition so the key is
scoped to this compartment. On GCP and Azure, Anthropic enforces the compartment
binding automatically; you do not need to reference this value in your key
configuration. See the CMEK integration guide for the required key
configuration; unless your organization is on Claude Platform on AWS, it
includes a separate value used during key validation. On Claude Platform on AWS
there is no separate validation value: your organization's own key is validated
against this Workspace's own value when it is attached, so if its key policy
uses the compartment condition, add this value to it before attaching the key.
- `created_at` (String) RFC 3339 datetime string indicating when the Workspace was created.
- `data_residency` (Attributes) Data residency configuration. (see [below for nested schema](#nestedatt--items--data_residency))
- `display_color` (String) Hex color code representing the Workspace in the Anthropic Console.
- `external_key_id` (String) ID of the customer-managed encryption key (CMEK) configuration to use for this
Workspace. Setting this field requires CMEK to be enabled for your
organization. When set, data stored for this Workspace is encrypted with the
referenced key. Create key configurations with the External Keys API. On
Claude Platform on AWS the value for an AWS KMS key is the key's ARN, and your
organization's own key must be a single-Region key in the same Region as the
Workspace. If that key is outside the Workspace's AWS account, it can be attached
only by updating an active Workspace. On that platform the key is validated
against this Workspace when it is attached, so a key-policy problem is reported
as an error on this request. This field is write-once: once a key is attached to
a Workspace it cannot be detached or replaced. To rotate key material, rotate
the underlying key on your cloud KMS; the `external_key_id` stays the same.
- `id` (String) ID of the Workspace.
- `name` (String) Name of the Workspace.
- `tags` (Map of String) User-defined tags as string key-value pairs. Keys may not begin with `anthropic`.
- `user_profile_id` (String) ID of the user profile attached to the Workspace, or null if it has none. Every inference request through a Workspace that has a user profile must name that profile.

<a id="nestedatt--items--data_residency"></a>
### Nested Schema for `items.data_residency`

Read-Only:

- `allowed_inference_geos` (List of String) Permitted inference geo values. 'unrestricted' means all geos are allowed.
Here the API value "unrestricted" is the one-element list `["unrestricted"]`.
- `default_inference_geo` (String) Default inference geo applied when requests omit the parameter.
Available values: "global", "us".
- `workspace_geo` (String) Geographic region for workspace data storage. Immutable after creation.
Available values: "us".
